---
title: Claude Opus 5.6
url: https://platform.claude.com/docs/en/models/opus-5-6/overview
description: "Claude Opus 5.6 at a glance: what it's for, model IDs on every platform, context window, output limits, pricing, availability, and the guides and resources for building with it."
---

**Latest.** Released December 21, 2026.

For long-running agentic coding and knowledge work

Model ID: `claude-opus-5-6`

Context window: 1M tokens · Max output: 128K tokens · Input pricing: $4 / MTok · Output pricing: $20 / MTok

[Announcement](https://www.anthropic.com/claude-opus-5-6-and-sonnet-5-6) · [What’s new](https://platform.claude.com/docs/en/models/opus-5-6/whats-new-opus-5-6) · [Migration guide](https://platform.claude.com/docs/en/models/opus-5-6/migration-guide)

Let Claude help you build with Claude Opus 5.6

Migrate an existing project:

```text
/claude-api migrate this project to claude-opus-5-6
```

Check what would break:

```text
/claude-api list what breaks moving to claude-opus-5-6. Don’t edit code.
```

Update prompts:

```text
/claude-api update this project’s prompts for claude-opus-5-6. Only fix behavior that I confirm.
```

Start fresh:

```text
/claude-api build a small app that uses claude-opus-5-6
```

## About Claude Opus 5.6

Claude Opus 5.6 is built for long-running agentic coding and knowledge work, and it’s the model to start with for most workloads. Typical uses include multihour autonomous coding agents, large-scale refactoring, complex systems engineering, vision-heavy workflows, and computer use. Adaptive [thinking](https://platform.claude.com/docs/en/build-with-claude/thinking) is always on, and you control its depth with [effort](https://platform.claude.com/docs/en/build-with-claude/effort).

Claude Opus 5.6 requires 30-day data retention unless your organization is eligible to use it with zero data retention. On the Claude API, a request that doesn’t meet this requirement returns a 400 error. If you use zero data retention or a cloud platform, check [Model-specific data retention requirements](https://platform.claude.com/docs/en/manage-claude/api-and-data-retention#model-specific-data-retention-requirements) first.

## Guides

<CardGroup cols={3}>
  <Card title="What’s new" icon="sparkle" href="https://platform.claude.com/docs/en/models/opus-5-6/whats-new-opus-5-6">
    Review the capabilities and breaking changes in Claude Opus 5.6.
  </Card>

  <Card title="Prompting" icon="lightbulb" href="https://platform.claude.com/docs/en/build-with-claude/prompt-engineering/prompting-claude-opus-5-6">
    Get the best results from Claude Opus 5.6.
  </Card>

  <Card title="Migration" icon="arrows-left-right" href="https://platform.claude.com/docs/en/models/opus-5-6/migration-guide">
    Move your code from an earlier model to Claude Opus 5.6.
  </Card>
</CardGroup>

## Specifications

### Model IDs

| Platform | Model ID |
| :---- | :---- |
| Claude API | `claude-opus-5-6` |
| [Amazon Bedrock (bedrock-runtime)](https://platform.claude.com/docs/en/build-with-claude/claude-on-amazon-bedrock-legacy) | `global.anthropic.claude-opus-5-6` |
| [Claude Models on Google Cloud (Google managed)](https://platform.claude.com/docs/en/build-with-claude/claude-models-on-google-cloud/google-managed) | `claude-opus-5-6` |
| [Microsoft Foundry](https://platform.claude.com/docs/en/build-with-claude/claude-in-microsoft-foundry) | `claude-opus-5-6` |
| [Claude Platform on AWS](https://platform.claude.com/docs/en/build-with-claude/claude-platform-on-aws) | `claude-opus-5-6` |
| [Claude Models on Google Cloud (Anthropic managed)](https://platform.claude.com/docs/en/build-with-claude/claude-models-on-google-cloud/anthropic-managed) | `claude-opus-5-6` |

### Pricing

| Feature | Value |
| :---- | :---- |
| Input | $4 / MTok |
| Output | $20 / MTok |
| [5m cache write](https://platform.claude.com/docs/en/build-with-claude/prompt-caching) | $5 / MTok |
| [1h cache write](https://platform.claude.com/docs/en/build-with-claude/prompt-caching) | $8 / MTok |
| [Cache read](https://platform.claude.com/docs/en/build-with-claude/prompt-caching) | $0.20 / MTok |
| [Batch API](https://platform.claude.com/docs/en/build-with-claude/batch-processing) | 50% discount on input and output |

[Full price list](https://platform.claude.com/docs/en/about-claude/pricing)

### Capabilities

| Feature | Value |
| :---- | :---- |
| [Context window](https://platform.claude.com/docs/en/build-with-claude/context-windows) | 1M tokens |
| Max output | 128K tokens |
| [Thinking](https://platform.claude.com/docs/en/build-with-claude/thinking) | Adaptive (always on) |
| [Default effort](https://platform.claude.com/docs/en/build-with-claude/effort) | `medium` |
| Comparative latency | Moderate |
| Input → output | Text and images → text |
| Reliable knowledge cutoff | Oct 2026 |
| Training data cutoff | Oct 2026 |

### Availability

| Feature | Value |
| :---- | :---- |
| [Status](https://platform.claude.com/docs/en/about-claude/model-deprecations) | Active (latest) |
| Released | December 21, 2026 |
| Retirement | Not sooner than December 21, 2027 |
| Platforms | Claude API, [Amazon Bedrock (bedrock-runtime)](https://platform.claude.com/docs/en/build-with-claude/claude-on-amazon-bedrock-legacy), [Claude Models on Google Cloud (Google managed)](https://platform.claude.com/docs/en/build-with-claude/claude-models-on-google-cloud/google-managed), [Microsoft Foundry](https://platform.claude.com/docs/en/build-with-claude/claude-in-microsoft-foundry), [Claude Platform on AWS](https://platform.claude.com/docs/en/build-with-claude/claude-platform-on-aws), [Claude Models on Google Cloud (Anthropic managed)](https://platform.claude.com/docs/en/build-with-claude/claude-models-on-google-cloud/anthropic-managed) |

On Microsoft Foundry, Claude Opus 5.6 requires the **Hosted on Anthropic** [hosting option](https://platform.claude.com/docs/en/build-with-claude/claude-in-microsoft-foundry#hosting-options).

## Compare models

| Model | Context | Max output | Price / MTok | Latency | Thinking | Default effort | Knowledge cutoff |
| :---- | :---- | :---- | :---- | :---- | :---- | :---- | :---- |
| [Claude Fable 5.2](https://platform.claude.com/docs/en/models/fable-5-2/overview) | 1M | 128K | $8 / $40 | Moderate | Adaptive (always on) | `high` | Jun 2026 |
| **Claude Opus 5.6** (this model) | 1M | 128K | $4 / $20 | Moderate | Adaptive (always on) | `medium` | Oct 2026 |
| [Claude Sonnet 5.6](https://platform.claude.com/docs/en/models/sonnet-5-6/overview) | 1M | 128K | $2 / $10 | Fast | Adaptive (always on) | `medium` | Oct 2026 |
| [Claude Haiku 5.5](https://platform.claude.com/docs/en/models/haiku-5-5/overview) | 1M | 128K | From $0.10 / $0.50 | Fastest | Adaptive | `medium` | Jun 2026 |

* **Context:** 1M tokens is roughly 555k words or 2.5M Unicode characters on the current tokenizer (introduced with Claude Opus 4.7); models before it fit about 750k words in 1M tokens. 200k tokens is roughly 150k words.
* **Max output:** Synchronous Messages API limit. On the Message Batches API, Claude Opus 5.5, Claude Opus 5, Claude Sonnet 5.5, Claude Sonnet 5, Claude Haiku 5.5, Claude Opus 4.8, Claude Opus 4.7, Claude Opus 4.6, and Claude Sonnet 4.6 support up to 300k output tokens with the output-300k-2026-03-24 beta header.
* **Price / MTok:** Input / output, base price per million tokens. Batch API requests are 50% off; prompt caching reads cost 10% of the base input price (2.5% on Claude Fable 5.2, Claude Mythos 5.2, Claude Fable 5.1, and Claude Mythos 5.1, 5% on Claude Opus 5.6, Claude Opus 5.5, Claude Sonnet 5.6, and Claude Sonnet 5.5). See Pricing for the full list.
* **Latency:** Comparative latency, relative to the current lineup, as published in the models overview. Actual latency depends on prompt length, output length, and thinking effort.
* **Thinking:** Adaptive thinking lets the model decide how much to think, steered by effort. Extended thinking is the manual budget\_tokens mode on earlier models.
* **Default effort:** The effort parameter’s default on the Claude API. Models without a value don’t support the parameter.
* **Knowledge cutoff:** Reliable knowledge cutoff: the date through which the model’s knowledge is most extensive and reliable.

## Reference

<CardGroup cols={3}>
  <Card title="Request requirements" icon="check" href="https://platform.claude.com/docs/en/models/opus-5-6/migration-guide#request-requirements">
    Settings that can return a 400 error, such as forced tool use, prefill, and sampling parameters.
  </Card>

  <Card title="Preserved thinking" icon="brain" href="https://platform.claude.com/docs/en/build-with-claude/preserved-thinking">
    Why editing earlier turns can return a 400 error when you send thinking blocks back.
  </Card>

  <Card title="System prompt" icon="text" href="https://platform.claude.com/docs/en/release-notes/system-prompts/claude-opus-5-6">
    The system prompt Claude Opus 5.6 uses on claude.ai and the Claude apps.
  </Card>

  <Card title="Choosing the right model" icon="compass" href="https://platform.claude.com/docs/en/about-claude/models/choosing-a-model">
    How to weigh capabilities, speed, and cost.
  </Card>

  <Card title="Model IDs and versioning" icon="fingerprint" href="https://platform.claude.com/docs/en/about-claude/models/model-ids-and-versions">
    How model IDs, aliases, and pinned snapshots work.
  </Card>

  <Card title="Models API" icon="code" href="https://platform.claude.com/docs/en/api/models/list">
    How to query a model’s limits and capabilities from code.
  </Card>
</CardGroup>

## Additional resources

<CardGroup cols={3}>
  <Card title="System card" icon="file" href="https://www.anthropic.com/document/claude-opus-5-6-sonnet-5-6-system-card">
    Safety evaluations and deployment decisions for Claude Opus 5.6.
  </Card>

  <Card title="Announcement" icon="rocket" href="https://www.anthropic.com/claude-opus-5-6-and-sonnet-5-6">
    The Claude Opus 5.6 launch post on anthropic.com.
  </Card>
</CardGroup>