---
title: Claude Opus 5.6 migration guide
url: https://platform.claude.com/docs/en/models/opus-5-6/migration-guide
description: Switch to Claude Opus 5.6 from Claude Opus 5.5, earlier Opus models, or Claude Sonnet 5 or later with this migration guide. The guidance to enable Claude Opus 5.6 includes the new model ID, thinking block rules, request settings that return errors, and a checklist for each starting model.
---

Let Claude help you migrate your code

Migrate an existing project:

```text
/claude-api migrate this project to claude-opus-5-6
```

Check what would break:

```text
/claude-api list what breaks moving to claude-opus-5-6. Don’t edit code.
```

Explain it:

```text
Read https://platform.claude.com/docs/en/models/opus-5-6/migration-guide and explain what changes moving to Claude Opus 5.6
```

<Note>
  This guide covers migrating [Messages API](https://platform.claude.com/docs/en/build-with-claude/working-with-messages) code. If you use [Claude Managed Agents](https://platform.claude.com/docs/en/managed-agents/overview), follow the [steps for moving an agent to a new model](https://platform.claude.com/docs/en/managed-agents/migration#prepare-for-the-new-model).
</Note>

If you change only the model ID, requests that work on your current model can return a 400 error on Claude Opus 5.6. For background, read [What’s new in Claude Opus 5.6](https://platform.claude.com/docs/en/models/opus-5-6/whats-new-opus-5-6).

<Where from-model="opus-5-5" label="Claude Opus 5.5">

Claude Opus 5.6 has the [same prices](https://platform.claude.com/docs/en/about-claude/pricing#model-pricing) as Claude Opus 5.5, and your settings for thinking and tool choice carry over. Check two things first: the [data retention requirement](https://platform.claude.com/docs/en/models/opus-5-6/migration-guide#data-retention), and whether your code [edits earlier turns](https://platform.claude.com/docs/en/models/opus-5-6/migration-guide#keep-earlier-turns-unchanged).

</Where>

<Where from-model="opus-5" label="Claude Opus 5">

Claude Opus 5.6 [costs less per token](https://platform.claude.com/docs/en/about-claude/pricing#model-pricing) than Claude Opus 5. Among other changes, you can’t disable thinking or force a tool call, and the default effort is lower.

</Where>

<Where from-model="opus-4-8" label="Claude Opus 4.8">

Claude Opus 5.6 [costs less per token](https://platform.claude.com/docs/en/about-claude/pricing#model-pricing) than Claude Opus 4.8. Among other changes, thinking is always on, you can’t force a tool call, and the default effort is lower.

</Where>

<Where from-model="opus-4-7" label="Claude Opus 4.7">

Claude Opus 5.6 [costs less per token](https://platform.claude.com/docs/en/about-claude/pricing#model-pricing) than Claude Opus 4.7. Among other changes, thinking is always on, you can’t force a tool call, and the default effort is lower.

</Where>

<Where from-model="opus-4-6" label="Claude Opus 4.6">

Claude Opus 5.6 [costs less per token](https://platform.claude.com/docs/en/about-claude/pricing#model-pricing) than Claude Opus 4.6, but the same text can take more tokens. Among other changes, thinking is always on, and the model rejects thinking budgets and sampling parameters.

</Where>

<Where from-model="opus-4-5" label="Claude Opus 4.5">

Claude Opus 5.6 [costs less per token](https://platform.claude.com/docs/en/about-claude/pricing#model-pricing) than Claude Opus 4.5, but the same text can take more tokens. Among other changes, thinking is always on, and the model rejects thinking budgets, sampling parameters, and prefill.

</Where>

<Where from-model="opus-4-1" label="Claude Opus 4.1">

Claude Opus 5.6 [costs less per token](https://platform.claude.com/docs/en/about-claude/pricing#model-pricing) than Claude Opus 4.1, but the same text can take more tokens. Among other changes, thinking is always on, and the model rejects thinking budgets, sampling parameters, and prefill.

</Where>

<Where from-model="sonnet-5-5" label="Claude Sonnet 5.5">

Claude Opus 5.6 has [higher input and output prices](https://platform.claude.com/docs/en/about-claude/pricing#model-pricing) than Claude Sonnet 5.5. Among other changes, it has a [data retention requirement](https://platform.claude.com/docs/en/models/opus-5-6/migration-guide#data-retention) and a lower default effort, and it rejects the `between_tools` thinking type.

</Where>

<Where from-model="sonnet-5" label="Claude Sonnet 5">

Claude Opus 5.6 has [higher input and output prices](https://platform.claude.com/docs/en/about-claude/pricing#model-pricing) than Claude Sonnet 5. Among other changes, you can’t disable thinking or force a tool call, and the default effort is lower.

</Where>

<Where from-model="sonnet-5-6" label="Claude Sonnet 5.6">

Claude Opus 5.6 has [higher input and output prices](https://platform.claude.com/docs/en/about-claude/pricing#model-pricing) than Claude Sonnet 5.6. Your settings for thinking and tool choice carry over, and both models default to `medium` effort. Check the [data retention requirement](https://platform.claude.com/docs/en/models/opus-5-6/migration-guide#data-retention), and [replace any Sonnet model](https://platform.claude.com/docs/en/models/opus-5-6/migration-guide#request-requirements) that you name as an advisor or a fallback.

</Where>

Select your model under **Migrating from** to see its changes and its [migration checklist](https://platform.claude.com/docs/en/models/opus-5-6/migration-guide#migration-checklist). For an Opus model before Claude Opus 4.1, select Claude Opus 4.1. For a Sonnet model before Claude Sonnet 5, first follow the Claude Sonnet guide in [Migration guides](https://platform.claude.com/docs/en/about-claude/models/migration-guide).

## Update the model ID

Replace your model ID, such as <Where from-model="opus-5-5" label="Claude Opus 5.5">`claude-opus-5-5`</Where> <Where from-model="opus-5" label="Claude Opus 5">`claude-opus-5`</Where> <Where from-model="opus-4-8" label="Claude Opus 4.8">`claude-opus-4-8`</Where> <Where from-model="opus-4-7" label="Claude Opus 4.7">`claude-opus-4-7`</Where> <Where from-model="opus-4-6" label="Claude Opus 4.6">`claude-opus-4-6`</Where> <Where from-model="opus-4-5" label="Claude Opus 4.5">`claude-opus-4-5`</Where> <Where from-model="opus-4-1" label="Claude Opus 4.1">`claude-opus-4-1`</Where> <Where from-model="sonnet-5-5" label="Claude Sonnet 5.5">`claude-sonnet-5-5`</Where> <Where from-model="sonnet-5" label="Claude Sonnet 5">`claude-sonnet-5`</Where> <Where from-model="sonnet-5-6" label="Claude Sonnet 5.6">`claude-sonnet-5-6`</Where>, with the Claude Opus 5.6 ID for your platform:

| Platform | Claude Opus 5.6 |
| ----- | ----- |
| Claude API | `claude-opus-5-6` |
| Amazon Bedrock (`bedrock-runtime`) | `global.anthropic.claude-opus-5-6` |
| Claude Platform on AWS | `claude-opus-5-6` |
| Claude Models on Google Cloud (Anthropic managed) | `claude-opus-5-6` |
| Claude Models on Google Cloud (Google managed) | `claude-opus-5-6` |
| Microsoft Foundry | `claude-opus-5-6` |

`claude-opus-5-6` is a fixed model ID with no date suffix and no separate alias. Some setups need another step:

* **SDK constants:** Update to the [latest version of your SDK](https://platform.claude.com/docs/en/cli-sdks-libraries/overview#latest-versions) to get the model’s constant. If that’s a new major version, also [migrate to API version `2026-10-21`](https://platform.claude.com/docs/en/api/migration-2026-10-21).
* **Frameworks and gateways:** If yours adapts requests by model ID, check that your release recognizes this one. Otherwise, it might reject the ID or send settings that Claude Opus 5.6 rejects.
* **Amazon Bedrock endpoints:** The ID in the table is for `bedrock-runtime` (the `InvokeModel` and `Converse` APIs). If you call `bedrock-mantle`, check its [supported models](https://platform.claude.com/docs/en/build-with-claude/claude-in-amazon-bedrock#supported-models). If Claude Opus 5.6 isn’t listed, call `bedrock-runtime` instead. Before you change endpoints, check [support for the features you use](https://platform.claude.com/docs/en/build-with-claude/claude-on-amazon-bedrock-legacy#feature-support), such as token counting.
* **Amazon Bedrock regions:** The `global` prefix lets AWS route your requests worldwide. To keep them in one geography, you need that geography’s prefix. Before you switch, [check which prefixes Claude Opus 5.6 takes](https://platform.claude.com/docs/en/build-with-claude/claude-on-amazon-bedrock-legacy#api-model-ids), because it might not take yours.
* **Microsoft Foundry:** Create a Claude Opus 5.6 deployment, and send its name as the model ID. The model is [hosted only on Anthropic](https://platform.claude.com/docs/en/build-with-claude/claude-in-microsoft-foundry#hosting-options). <Where from-model="opus-5-5 opus-5 opus-4-8 sonnet-5-5 sonnet-5 sonnet-5-6" label="Claude Opus 5.5 or Claude Opus 5 or Claude Opus 4.8 or Claude Sonnet 5.5 or Claude Sonnet 5 or Claude Sonnet 5.6">If your current deployment is hosted on Azure, the switch changes where your prompts are processed.</Where>

<Where from-model="opus-4-6 opus-4-5 opus-4-1" label="Claude Opus 4.6 or Claude Opus 4.5 or Claude Opus 4.1">

* **Claude Models on Google Cloud (Google managed):** Regional endpoints don’t serve Claude Opus 5.6, so use a [global or multi-region endpoint](https://platform.claude.com/docs/en/build-with-claude/claude-models-on-google-cloud/google-managed#global-multi-region-and-regional-endpoints).

</Where>

## Request requirements

Whichever model you start from, a request that breaks one of these rules can return a 400 error:

* **Data retention:** Meet the model’s [data retention requirement](https://platform.claude.com/docs/en/models/opus-5-6/migration-guide#data-retention).
* **Thinking:** Omit `thinking` (csharp, go: `Thinking`) or set its type to `"adaptive"`. Either way, [adaptive thinking](https://platform.claude.com/docs/en/build-with-claude/thinking) is on. <Where from-model="opus-5 opus-4-8 opus-4-7 opus-4-6 opus-4-5 opus-4-1 sonnet-5" label="Claude Opus 5 or Claude Opus 4.8 or Claude Opus 4.7 or Claude Opus 4.6 or Claude Opus 4.5 or Claude Opus 4.1 or Claude Sonnet 5">For less thinking, [lower the effort level](https://platform.claude.com/docs/en/models/opus-5-6/migration-guide#thinking-cant-be-disabled).</Where>
* **History:** When you send thinking blocks back, [keep earlier turns unchanged](https://platform.claude.com/docs/en/models/opus-5-6/migration-guide#keep-earlier-turns-unchanged).
* **Tool choice:** Use the `tool_choice` (java, php: `toolChoice`; csharp, go: `ToolChoice`) type `auto` (the default) or `none`. <Where from-model="opus-5 opus-4-8 opus-4-7 opus-4-6 opus-4-5 opus-4-1 sonnet-5" label="Claude Opus 5 or Claude Opus 4.8 or Claude Opus 4.7 or Claude Opus 4.6 or Claude Opus 4.5 or Claude Opus 4.1 or Claude Sonnet 5">To get a tool call, [ask for it in the prompt](https://platform.claude.com/docs/en/models/opus-5-6/migration-guide#forced-tool-use).</Where>
* **Sampling parameters:** Omit [`temperature`, `top_p`, and `top_k`](https://platform.claude.com/docs/en/build-with-claude/thinking/reference/configuration#sampling-parameters).
* **Prefill:** Don’t end `messages` (csharp, go: `Messages`) with a prefilled assistant turn.
* **Computer use:** Declare the `computer_toolset_20260801` toolset, not an earlier tool version. <Where from-model="opus-5 opus-4-8 opus-4-7 opus-4-6 opus-4-5 opus-4-1 sonnet-5" label="Claude Opus 5 or Claude Opus 4.8 or Claude Opus 4.7 or Claude Opus 4.6 or Claude Opus 4.5 or Claude Opus 4.1 or Claude Sonnet 5">The toolset also [changes your agent loop](https://platform.claude.com/docs/en/models/opus-5-6/migration-guide#computer-use-toolset).</Where>
* **Advisor tool (beta):** Use a [supported advisor](https://platform.claude.com/docs/en/agents-and-tools/tool-use/advisor-tool#model-compatibility). The API rejects Sonnet models, Haiku models, and Opus models before Claude Opus 5. <Where from-model="opus-4-8 opus-4-7 opus-4-6 sonnet-5" label="Claude Opus 4.8 or Claude Opus 4.7 or Claude Opus 4.6 or Claude Sonnet 5">Every supported advisor [returns its advice encrypted](https://platform.claude.com/docs/en/agents-and-tools/tool-use/advisor-tool#result-variants), so update any code that reads the advice text.</Where>
* **Fallback models (beta):** In a `fallbacks` (csharp, go: `Fallbacks`) list, name only [permitted fallback models](https://platform.claude.com/docs/en/models/opus-5-6/migration-guide#fallback-models).

The following request meets these rules. Its [effort level](https://platform.claude.com/docs/en/build-with-claude/effort#recommended-effort-levels) controls how much the model thinks: `low`, `medium` (the default), `high`, `xhigh`, or `max`.

<CodeGroup>
  <CodeGroupItem>
    This request sends the access token from your [CLI sign-in](https://platform.claude.com/docs/en/manage-claude/authentication#sign-in-with-the-cli). A workload, such as a CI job, uses a token from [Workload Identity Federation](https://platform.claude.com/docs/en/manage-claude/workload-identity-federation#authenticate-from-your-workload) instead. If you have a Developer API key, [send the key in place of the token](https://platform.claude.com/docs/en/manage-claude/api-keys#run-the-docs-samples-with-a-key).

    ```bash cURL
    curl https://api.anthropic.com/v1/messages \
      -H "Authorization: Bearer $(ant auth print-credentials --access-token)" \
      -H "anthropic-version: 2026-10-21" \
      -H "content-type: application/json" \
      -d '{
        "model": "claude-opus-5-6",
        "max_tokens": 4096,
        "messages": [{
          "role": "user",
          "content": "Analyze the trade-offs between microservices and monolithic architectures"
        }],
        "output_config": {
          "effort": "medium"
        }
      }'
    ```
  </CodeGroupItem>

  ```bash CLI
  ant messages create \
    --model claude-opus-5-6 \
    --max-tokens 4096 \
    --output-config '{effort: medium}' \
    --message '{role: user, content: "Analyze the trade-offs between microservices and monolithic architectures"}'
  ```

  ```python Python
  client = anthropic.Anthropic()

  response = client.messages.create(
      model="claude-opus-5-6",
      max_tokens=4096,
      messages=[
          {
              "role": "user",
              "content": "Analyze the trade-offs between microservices and monolithic architectures",
          }
      ],
      output_config={"effort": "medium"},
  )

  for block in response.content:
      if block.type == "text":
          print(block.text)
  ```

  ```typescript TypeScript
  const client = new Anthropic();

  const response = await client.messages.create({
    model: "claude-opus-5-6",
    max_tokens: 4096,
    messages: [
      {
        role: "user",
        content: "Analyze the trade-offs between microservices and monolithic architectures"
      }
    ],
    output_config: {
      effort: "medium"
    }
  });

  const textBlock = response.content.find((block) => block.type === "text");
  console.log(textBlock?.text);
  ```

  ```csharp C#
  AnthropicClient client = new();

  var parameters = new MessageCreateParams
  {
      Model = Model.ClaudeOpus5_6,
      MaxTokens = 4096,
      Messages = [
          new UserMessageParam
          {
              Content = "Analyze the trade-offs between microservices and monolithic architectures"
          }
      ],
      OutputConfig = new OutputConfig
      {
          Effort = Effort.Medium
      }
  };

  var message = await client.Messages.Create(parameters);
  foreach (var block in message.Content)
  {
      if (block.TryPickText(out var textBlock))
      {
          Console.WriteLine(textBlock.Text);
      }
  }
  ```

  ```go Go
  client := anthropic.NewClient()

  response, err := client.Messages.New(context.TODO(), anthropic.MessageNewParams{
  	Model:     anthropic.ModelClaudeOpus5_6,
  	MaxTokens: 4096,
  	Messages: []anthropic.MessageParam{
  		anthropic.NewUserMessage(anthropic.NewTextBlock("Analyze the trade-offs between microservices and monolithic architectures")),
  	},
  	OutputConfig: anthropic.OutputConfigParam{
  		Effort: anthropic.OutputConfigEffortMedium,
  	},
  })
  if err != nil {
  	log.Fatal(err)
  }
  for _, block := range response.Content {
  	if textBlock, ok := block.AsAny().(anthropic.TextBlock); ok {
  		fmt.Println(textBlock.Text)
  	}
  }
  ```

  ```java Java
  AnthropicClient client = AnthropicOkHttpClient.fromEnv();

  MessageCreateParams params = MessageCreateParams.builder()
      .model(Model.CLAUDE_OPUS_5_6)
      .maxTokens(4096L)
      .addUserMessage("Analyze the trade-offs between microservices and monolithic architectures")
      .outputConfig(OutputConfig.builder()
          .effort(OutputConfig.Effort.MEDIUM)
          .build())
      .build();

  Message response = client.messages().create(params);
  response.content().stream()
      .flatMap(block -> block.text().stream())
      .forEach(textBlock -> IO.println(textBlock.text()));
  ```

  ```php PHP
  $client = new Client();

  $message = $client->messages->create(
      maxTokens: 4096,
      messages: [
          ['role' => 'user', 'content' => 'Analyze the trade-offs between microservices and monolithic architectures']
      ],
      model: Model::CLAUDE_OPUS_5_6,
      outputConfig: ['effort' => 'medium'],
  );

  foreach ($message->content as $block) {
      if ($block instanceof \Anthropic\Messages\TextBlock) {
          echo $block->text, PHP_EOL;
      }
  }
  ```

  ```ruby Ruby
  client = Anthropic::Client.new

  message = client.messages.create(
    model: Anthropic::Model::CLAUDE_OPUS_5_6,
    max_tokens: 4096,
    messages: [
      { role: "user", content: "Analyze the trade-offs between microservices and monolithic architectures" }
    ],
    output_config: {
      effort: "medium"
    }
  )

  message.content.each do |block|
    puts block.text if block.is_a?(Anthropic::Models::TextBlock)
  end
  ```

  ```rust Rust
  let client = Client::from_env()?;

  let question = MessageParam::user(
      "Analyze the trade-offs between microservices and monolithic architectures",
  );
  let params = MessageCreateParams::builder()
      .model(Model::ClaudeOpus5_6)
      .max_tokens(4096)
      .messages([question])
      .output_config(OutputConfig::new().effort(EffortLevel::Medium))
      .build();
  let response = client.messages().create(params).await?;

  println!("{}", response.text());
  ```
</CodeGroup>

Read the response by block type, because `thinking` blocks can come first. This page’s examples set low output limits, so [revisit the limit](https://platform.claude.com/docs/en/models/opus-5-6/migration-guide#recommended-changes-from-claude-opus-5-5) when you copy one.

## Breaking changes

These changes can make a request fail or break the code that handles its response.

### 30-day data retention is required, except for eligible organizations

Claude Opus 5.6 [requires 30-day data retention](https://platform.claude.com/docs/en/models/opus-5-6/whats-new-opus-5-6#data-retention) unless your organization is eligible to use it with zero data retention (ZDR). It’s a [Covered Model](https://platform.claude.com/docs/en/manage-claude/api-and-data-retention#model-specific-data-retention-requirements), and your current model isn’t.

On the Claude API, a request that doesn’t meet the requirement returns a 400 error. What you do depends on your organization’s arrangement:

* **Standard data retention:** Nothing changes.
* **[Enterprise Frontier Safeguards ZDR](https://platform.claude.com/docs/en/manage-claude/enterprise-frontier-safeguards/overview):** You can use Claude Opus 5.6 under this arrangement.
* **[Legacy ZDR](https://platform.claude.com/docs/en/manage-claude/api-and-data-retention#zero-data-retention-zdr-scope):** This is any other ZDR arrangement. Before you move traffic, [check whether you can use the model under Legacy ZDR](https://platform.claude.com/docs/en/manage-claude/api-and-data-retention#legacy-zdr-eligibility). Not every organization can, and some need approval or must accept terms first.

If your Legacy ZDR arrangement doesn’t cover Claude Opus 5.6, [enable 30-day retention for a workspace](https://platform.claude.com/docs/en/manage-claude/api-and-data-retention#enable-30-day-retention-for-a-workspace) and call the model from there. The setting applies to the whole workspace, so keep any workload that needs Legacy ZDR in another workspace, on a model that doesn’t require retention.

The requirement also applies on cloud platforms, where you [might need to turn on data retention](https://platform.claude.com/docs/en/manage-claude/api-and-data-retention#model-specific-data-retention-requirements). On Amazon Bedrock, retention that your account already turned on for another model can also apply to this one. Before you switch, read about [data retention on Amazon Bedrock](https://platform.claude.com/docs/en/build-with-claude/claude-on-amazon-bedrock-legacy#data-retention), including who can use the model in AWS GovCloud (US).

On Claude Models on Google Cloud (Google managed), requests return a 403 error until you [turn on data sharing](https://platform.claude.com/docs/en/build-with-claude/claude-models-on-google-cloud/google-managed#data-sharing). Projects approved to use the model with ZDR are exempt.

<Where from-model="opus-5 opus-4-8 opus-4-7 opus-4-6 opus-4-5 opus-4-1 sonnet-5" label="Claude Opus 5 or Claude Opus 4.8 or Claude Opus 4.7 or Claude Opus 4.6 or Claude Opus 4.5 or Claude Opus 4.1 or Claude Sonnet 5">

### Thinking can’t be disabled

A request with `thinking: {"type": "disabled"}` returns a 400 error:

```text wrap
"thinking.type.disabled" is not supported for this model. Use "thinking.type.adaptive" and to minimize thinking, set "output_config.effort" to "low".
```

Change the type to `"adaptive"` or omit `thinking` (csharp, go: `Thinking`). Where you disabled thinking to save tokens, use a lower [effort](https://platform.claude.com/docs/en/build-with-claude/effort) level.

Before, on a model such as Claude Opus 5:

<CodeGroup>
  ```bash cURL
  curl https://api.anthropic.com/v1/messages \
    -H "Authorization: Bearer $(ant auth print-credentials --access-token)" \
    -H "anthropic-version: 2026-10-21" \
    -H "content-type: application/json" \
    -d '{
      "model": "claude-opus-5",
      "max_tokens": 16000,
      "thinking": {"type": "disabled"},
      "messages": [{"role": "user", "content": "..."}]
    }'
  ```

  ```bash CLI
  ant messages create \
    --model claude-opus-5 \
    --max-tokens 16000 \
    --thinking '{type: disabled}' \
    --message '{role: user, content: "..."}'
  ```

  ```python Python
  client.messages.create(
      model="claude-opus-5",
      max_tokens=16000,
      thinking={"type": "disabled"},
      messages=[{"role": "user", "content": "..."}],
  )
  ```

  ```typescript TypeScript
  await client.messages.create({
    model: "claude-opus-5",
    max_tokens: 16000,
    thinking: { type: "disabled" },
    messages: [{ role: "user", content: "..." }]
  });
  ```

  ```csharp C#
  await client.Messages.Create(new MessageCreateParams
  {
      Model = Model.ClaudeOpus5,
      MaxTokens = 16000,
      Thinking = new ThinkingConfigDisabled(),
      Messages = [new UserMessageParam { Content = "..." }],
  });
  ```

  ```go Go
  client.Messages.New(context.TODO(), anthropic.MessageNewParams{
  	Model:     anthropic.ModelClaudeOpus5,
  	MaxTokens: 16000,
  	Thinking: anthropic.ThinkingConfigParamUnion{
  		OfDisabled: &anthropic.ThinkingConfigDisabledParam{},
  	},
  	Messages: []anthropic.MessageParam{
  		anthropic.NewUserMessage(anthropic.NewTextBlock("...")),
  	},
  })
  ```

  ```java Java
  MessageCreateParams params = MessageCreateParams.builder()
      .model(Model.CLAUDE_OPUS_5)
      .maxTokens(16000L)
      .thinking(ThinkingConfigDisabled.builder().build())
      .addUserMessage("...")
      .build();

  client.messages().create(params);
  ```

  ```php PHP
  $client->messages->create(
      model: Model::CLAUDE_OPUS_5,
      maxTokens: 16000,
      thinking: ThinkingConfigDisabled::with(),
      messages: [['role' => 'user', 'content' => '...']],
  );
  ```

  ```ruby Ruby
  client.messages.create(
    model: Anthropic::Model::CLAUDE_OPUS_5,
    max_tokens: 16000,
    thinking: Anthropic::ThinkingConfigDisabled.new,
    messages: [{ role: "user", content: "..." }]
  )
  ```

  ```rust Rust
  let params = MessageCreateParams::builder()
      .model(Model::ClaudeOpus5)
      .max_tokens(16_000)
      .thinking(ThinkingConfigParam::disabled())
      .messages([MessageParam::user("...")])
      .build();
  client.messages().create(params).await?;
  ```
</CodeGroup>

After, on Claude Opus 5.6:

<CodeGroup>
  ```bash cURL
  # thinking is always on; effort is the control
  curl https://api.anthropic.com/v1/messages \
    -H "Authorization: Bearer $(ant auth print-credentials --access-token)" \
    -H "anthropic-version: 2026-10-21" \
    -H "content-type: application/json" \
    -d '{
      "model": "claude-opus-5-6",
      "max_tokens": 16000,
      "output_config": {"effort": "low"},
      "messages": [{"role": "user", "content": "..."}]
    }'
  ```

  ```bash CLI
  # thinking is always on; effort is the control
  ant messages create \
    --model claude-opus-5-6 \
    --max-tokens 16000 \
    --output-config '{effort: low}' \
    --message '{role: user, content: "..."}'
  ```

  ```python Python
  client.messages.create(
      model="claude-opus-5-6",
      max_tokens=16000,
      output_config={"effort": "low"},  # thinking is always on; effort is the control
      messages=[{"role": "user", "content": "..."}],
  )
  ```

  ```typescript TypeScript
  await client.messages.create({
    model: "claude-opus-5-6",
    max_tokens: 16000,
    output_config: { effort: "low" }, // thinking is always on; effort is the control
    messages: [{ role: "user", content: "..." }]
  });
  ```

  ```csharp C#
  await client.Messages.Create(new MessageCreateParams
  {
      Model = Model.ClaudeOpus5_6,
      MaxTokens = 16000,
      OutputConfig = new() { Effort = Effort.Low }, // thinking is always on; effort is the control
      Messages = [new UserMessageParam { Content = "..." }],
  });
  ```

  ```go Go
  client.Messages.New(context.TODO(), anthropic.MessageNewParams{
  	Model:     anthropic.ModelClaudeOpus5_6,
  	MaxTokens: 16000,
  	OutputConfig: anthropic.OutputConfigParam{
  		Effort: anthropic.OutputConfigEffortLow, // thinking is always on; effort is the control
  	},
  	Messages: []anthropic.MessageParam{
  		anthropic.NewUserMessage(anthropic.NewTextBlock("...")),
  	},
  })
  ```

  ```java Java
  MessageCreateParams params = MessageCreateParams.builder()
      .model(Model.CLAUDE_OPUS_5_6)
      .maxTokens(16000L)
      // thinking is always on; effort is the control
      .outputConfig(OutputConfig.builder()
          .effort(OutputConfig.Effort.LOW)
          .build())
      .addUserMessage("...")
      .build();

  client.messages().create(params);
  ```

  ```php PHP
  $client->messages->create(
      model: Model::CLAUDE_OPUS_5_6,
      maxTokens: 16000,
      // thinking is always on; effort is the control
      outputConfig: OutputConfig::with(effort: Effort::LOW),
      messages: [['role' => 'user', 'content' => '...']],
  );
  ```

  ```ruby Ruby
  client.messages.create(
    model: Anthropic::Model::CLAUDE_OPUS_5_6,
    max_tokens: 16000,
    # thinking is always on; effort is the control
    output_config: { effort: Anthropic::OutputConfig::Effort::LOW },
    messages: [{ role: "user", content: "..." }]
  )
  ```

  ```rust Rust
  let params = MessageCreateParams::builder()
      .model(Model::ClaudeOpus5_6)
      .max_tokens(16_000)
      // thinking is always on; effort is the control
      .output_config(OutputConfig::new().effort(EffortLevel::Low))
      .messages([MessageParam::user("...")])
      .build();
  client.messages().create(params).await?;
  ```
</CodeGroup>

</Where>

<Where from-model="sonnet-5-5" label="Claude Sonnet 5.5">

### The `between_tools` thinking type returns an error

A request with `thinking: {"type": "between_tools"}`, which turns off up-front thinking on Claude Sonnet 5.5, returns a 400 error. Change the type to `"adaptive"` or omit `thinking` (csharp, go: `Thinking`). Use a lower [effort](https://platform.claude.com/docs/en/build-with-claude/effort) level where you want less thinking, and raise `max_tokens` (java, php: `maxTokens`; csharp, go: `MaxTokens`) to leave room for it.

Before, on Claude Sonnet 5.5:

```json
{
  "model": "claude-sonnet-5-5",
  "max_tokens": 4096,
  "thinking": { "type": "between_tools" },
  "messages": [{ "role": "user", "content": "..." }]
}
```

After, on Claude Opus 5.6:

```json
{
  "model": "claude-opus-5-6",
  "max_tokens": 16000,
  "output_config": { "effort": "low" },
  "messages": [{ "role": "user", "content": "..." }]
}
```

</Where>

<Where from-model="opus-4-6 opus-4-5 opus-4-1" label="Claude Opus 4.6 or Claude Opus 4.5 or Claude Opus 4.1">

### Thinking budgets return an error

A request with `thinking: {"type": "enabled", "budget_tokens": N}` returns a 400 error:

```text wrap
"thinking.type.enabled" is not supported for this model. Use "thinking.type.adaptive" and "output_config.effort" to control thinking behavior.
```

Change the type to `"adaptive"`, and replace the budget with one of the [effort levels](https://platform.claude.com/docs/en/build-with-claude/effort#effort-levels). Start at `medium`, and test several levels on your own tasks rather than translating a `budget_tokens` (java, php: `budgetTokens`; csharp, go: `BudgetTokens`) value.

Before, on a model such as Claude Opus 4.6:

<CodeGroup>
  ```bash cURL
  curl https://api.anthropic.com/v1/messages \
    -H "Authorization: Bearer $(ant auth print-credentials --access-token)" \
    -H "anthropic-version: 2026-10-21" \
    -H "content-type: application/json" \
    -d '{
      "model": "claude-opus-4-6",
      "max_tokens": 16000,
      "thinking": {
        "type": "enabled",
        "budget_tokens": 10000
      },
      "messages": [
        {
          "role": "user",
          "content": "..."
        }
      ]
    }'
  ```

  ```bash CLI
  ant messages create \
    --model claude-opus-4-6 \
    --max-tokens 16000 \
    --thinking '{type: enabled, budget_tokens: 10000}' \
    --message '{role: user, content: "..."}'
  ```

  ```python Python
  client.messages.create(
      model="claude-opus-4-6",
      max_tokens=16000,
      thinking={"type": "enabled", "budget_tokens": 10000},
      messages=[{"role": "user", "content": "..."}],
  )
  ```

  ```typescript TypeScript
  await client.messages.create({
    model: "claude-opus-4-6",
    max_tokens: 16000,
    thinking: { type: "enabled", budget_tokens: 10000 },
    messages: [{ role: "user", content: "..." }]
  });
  ```

  ```csharp C#
  AnthropicClient client = new();

  var parameters = new MessageCreateParams
  {
      Model = Model.ClaudeOpus4_6,
      MaxTokens = 16000,
      Thinking = new ThinkingConfigEnabled(budgetTokens: 10000),
      Messages = [new UserMessageParam { Content = "..." }]
  };

  var response = await client.Messages.Create(parameters);
  Console.WriteLine(response);
  ```

  ```go Go
  client := anthropic.NewClient()

  response, err := client.Messages.New(context.TODO(), anthropic.MessageNewParams{
  	Model:     anthropic.ModelClaudeOpus4_6,
  	MaxTokens: 16000,
  	Thinking:  anthropic.ThinkingConfigParamOfEnabled(10000),
  	Messages: []anthropic.MessageParam{
  		anthropic.NewUserMessage(anthropic.NewTextBlock("...")),
  	},
  })
  if err != nil {
  	log.Fatal(err)
  }
  fmt.Println(response)
  ```

  ```java Java
  AnthropicClient client = AnthropicOkHttpClient.fromEnv();

  MessageCreateParams params = MessageCreateParams.builder()
      .model(Model.CLAUDE_OPUS_4_6)
      .maxTokens(16000L)
      .enabledThinking(10000L)
      .addUserMessage("...")
      .build();

  Message response = client.messages().create(params);
  IO.println(response);
  ```

  ```php PHP
  $client = new Client();

  $message = $client->messages->create(
      maxTokens: 16000,
      messages: [['role' => 'user', 'content' => '...']],
      model: Model::CLAUDE_OPUS_4_6,
      thinking: ['type' => 'enabled', 'budgetTokens' => 10000],
  );
  ```

  ```ruby Ruby
  client = Anthropic::Client.new

  message = client.messages.create(
    model: Anthropic::Model::CLAUDE_OPUS_4_6,
    max_tokens: 16000,
    thinking: {
      type: "enabled",
      budget_tokens: 10000
    },
    messages: [
      { role: "user", content: "..." }
    ]
  )
  ```

  ```rust Rust
  let params = MessageCreateParams::builder()
      .model(Model::ClaudeOpus4_6)
      .max_tokens(16_000)
      .thinking(ThinkingConfigParam::enabled(10_000))
      .messages([MessageParam::user("...")])
      .build();
  client.messages().create(params).await?;
  ```
</CodeGroup>

After, on Claude Opus 5.6:

<CodeGroup>
  ```bash cURL
  curl https://api.anthropic.com/v1/messages \
    -H "Authorization: Bearer $(ant auth print-credentials --access-token)" \
    -H "anthropic-version: 2026-10-21" \
    -H "content-type: application/json" \
    -d '{
      "model": "claude-opus-5-6",
      "max_tokens": 16000,
      "thinking": {
        "type": "adaptive"
      },
      "output_config": {
        "effort": "medium"
      },
      "messages": [
        {
          "role": "user",
          "content": "..."
        }
      ]
    }'
  ```

  ```bash CLI
  ant messages create \
    --model claude-opus-5-6 \
    --max-tokens 16000 \
    --thinking '{type: adaptive}' \
    --output-config '{effort: medium}' \
    --message '{role: user, content: "..."}'
  ```

  ```python Python
  client.messages.create(
      model="claude-opus-5-6",
      max_tokens=16000,
      thinking={"type": "adaptive"},
      output_config={"effort": "medium"},  # or "max", "xhigh", "high", "low"
      messages=[{"role": "user", "content": "..."}],
  )
  ```

  ```typescript TypeScript
  await client.messages.create({
    model: "claude-opus-5-6",
    max_tokens: 16000,
    thinking: { type: "adaptive" },
    output_config: { effort: "medium" }, // or "max", "xhigh", "high", "low"
    messages: [{ role: "user", content: "..." }]
  });
  ```

  ```csharp C#
  AnthropicClient client = new();

  var parameters = new MessageCreateParams
  {
      Model = Model.ClaudeOpus5_6,
      MaxTokens = 16000,
      Thinking = new ThinkingConfigAdaptive(),
      OutputConfig = new OutputConfig { Effort = Effort.Medium }, // or Max, Xhigh, High, Low
      Messages = [new UserMessageParam { Content = "..." }]
  };

  var response = await client.Messages.Create(parameters);
  Console.WriteLine(response);
  ```

  ```go Go
  client := anthropic.NewClient()

  response, err := client.Messages.New(context.TODO(), anthropic.MessageNewParams{
  	Model:     anthropic.ModelClaudeOpus5_6,
  	MaxTokens: 16000,
  	Thinking: anthropic.ThinkingConfigParamUnion{
  		OfAdaptive: &anthropic.ThinkingConfigAdaptiveParam{},
  	},
  	OutputConfig: anthropic.OutputConfigParam{
  		Effort: anthropic.OutputConfigEffortMedium, // or Max, Xhigh, High, Low
  	},
  	Messages: []anthropic.MessageParam{
  		anthropic.NewUserMessage(anthropic.NewTextBlock("...")),
  	},
  })
  if err != nil {
  	log.Fatal(err)
  }
  fmt.Println(response)
  ```

  ```java Java
  AnthropicClient client = AnthropicOkHttpClient.fromEnv();

  MessageCreateParams params = MessageCreateParams.builder()
      .model(Model.CLAUDE_OPUS_5_6)
      .maxTokens(16000L)
      .thinking(ThinkingConfigAdaptive.builder().build())
      .outputConfig(OutputConfig.builder()
          .effort(OutputConfig.Effort.MEDIUM) // or MAX, XHIGH, HIGH, LOW
          .build())
      .addUserMessage("...")
      .build();

  Message response = client.messages().create(params);
  IO.println(response);
  ```

  ```php PHP
  $client = new Client();

  $message = $client->messages->create(
      maxTokens: 16000,
      messages: [['role' => 'user', 'content' => '...']],
      model: Model::CLAUDE_OPUS_5_6,
      thinking: ['type' => 'adaptive'],
      outputConfig: ['effort' => 'medium'], // or 'max', 'xhigh', 'high', 'low'
  );
  ```

  ```ruby Ruby
  client = Anthropic::Client.new

  message = client.messages.create(
    model: Anthropic::Model::CLAUDE_OPUS_5_6,
    max_tokens: 16000,
    thinking: {
      type: "adaptive"
    },
    output_config: {
      effort: "medium" # or "max", "xhigh", "high", "low"
    },
    messages: [
      { role: "user", content: "..." }
    ]
  )
  ```

  ```rust Rust
  let params = MessageCreateParams::builder()
      .model(Model::ClaudeOpus5_6)
      .max_tokens(16_000)
      .thinking(ThinkingConfigParam::adaptive())
      .output_config(OutputConfig::new().effort(EffortLevel::Medium)) // or Max, XHigh, High, Low
      .messages([MessageParam::user("...")])
      .build();
  client.messages().create(params).await?;
  ```
</CodeGroup>

</Where>

<Where from-model="opus-5 opus-4-8 opus-4-7 opus-4-6 opus-4-5 opus-4-1 sonnet-5-5 sonnet-5" label="Claude Opus 5 or Claude Opus 4.8 or Claude Opus 4.7 or Claude Opus 4.6 or Claude Opus 4.5 or Claude Opus 4.1 or Claude Sonnet 5.5 or Claude Sonnet 5">

### Responses can start with thinking blocks

Thinking is on for every Claude Opus 5.6 request, so any response can start with `thinking` blocks. <Where from-model="opus-4-8 opus-4-7 opus-4-6 opus-4-5 opus-4-1" label="Claude Opus 4.8 or Claude Opus 4.7 or Claude Opus 4.6 or Claude Opus 4.5 or Claude Opus 4.1">On your current model, thinking is off unless you ask for it.</Where> Make these changes if you haven’t already:

* **Read blocks by type:** Select content blocks by their `type`, not their position. Code such as `content[0].text` breaks, and so does a stream handler that treats the first block as text.
* **Send thinking blocks back unchanged:** When you return tool results, [echo the assistant message as you received it](https://platform.claude.com/docs/en/build-with-claude/thinking/reference/blocks#send-thinking-blocks-back), including empty blocks. Edited, reordered, or partly dropped thinking blocks return a 400 error.
* **Budget for thinking tokens:** They count toward `max_tokens` (java, php: `maxTokens`; csharp, go: `MaxTokens`) and are [billed as output tokens](https://platform.claude.com/docs/en/build-with-claude/thinking/pricing), even when their text isn’t returned. To spend fewer, lower the effort level.
* **Update prompts that stand in for thinking:** A prompt that asks for written-out reasoning, such as a `<thinking>` section, [can be refused](https://platform.claude.com/docs/en/build-with-claude/refusals-and-fallback/reference/categories#reasoning-extraction). Review any [prompts written for thinking disabled](https://platform.claude.com/docs/en/build-with-claude/prompt-engineering/prompting-claude-opus-5-5#prompts-written-for-thinking-disabled).

#### Show thinking text or progress updates

By default, `thinking` blocks are empty. That hides the model’s reasoning and its [progress updates](https://platform.claude.com/docs/en/build-with-claude/thinking/progress-updates): any text between tool calls that’s longer than a sentence or two. Shorter text stays in `text` blocks.

<Where from-model="opus-5 opus-4-8 opus-4-7 opus-4-6 opus-4-5 opus-4-1 sonnet-5" label="Claude Opus 5 or Claude Opus 4.8 or Claude Opus 4.7 or Claude Opus 4.6 or Claude Opus 4.5 or Claude Opus 4.1 or Claude Sonnet 5">Your current model returns all text between tool calls in `text` blocks.</Where> <Where from-model="sonnet-5-5" label="Claude Sonnet 5.5">With `between_tools`, Claude Sonnet 5.5 returns a summary in each progress update.</Where> <Where from-model="opus-4-6 opus-4-5 opus-4-1" label="Claude Opus 4.6 or Claude Opus 4.5 or Claude Opus 4.1">With thinking on, it also summarizes its reasoning by default.</Where> After you switch, your interface might stop showing this content, with no error. To [get summaries](https://platform.claude.com/docs/en/build-with-claude/thinking/reference/configuration#display-values), set the `display` (ruby: `display_`; csharp, go: `Display`) field of `thinking` (csharp, go: `Thinking`) to one of these values:

* **`"updates"` (beta):** Returns a summary of each progress update and keeps reasoning hidden. It needs the `thinking-display-updates-2026-08-18` beta header.
* **`"summarized"`:** Returns summaries of the progress updates and the reasoning, mixed together.

The following example asks for both kinds of summary:

<CodeGroup exclude="shell:cURL, shell:CLI">
  <CodeGroupItem language="cURL">
    In the request body, set `thinking` to `{"type": "adaptive", "display": "summarized"}`.
  </CodeGroupItem>

  <CodeGroupItem language="CLI">
    In the request body, set `thinking` to `{"type": "adaptive", "display": "summarized"}`.
  </CodeGroupItem>

  ```python Python
  thinking = {
      "type": "adaptive",
      "display": "summarized",
  }
  ```

  ```typescript TypeScript
  const thinking = {
    type: "adaptive",
    display: "summarized"
  };
  ```

  ```csharp C#
  var thinking = new ThinkingConfigAdaptive { Display = Display.Summarized };
  ```

  ```go Go
  thinking := anthropic.ThinkingConfigParamUnion{
  	OfAdaptive: &anthropic.ThinkingConfigAdaptiveParam{
  		Display: anthropic.ThinkingConfigAdaptiveDisplaySummarized,
  	},
  }
  ```

  ```java Java
  ThinkingConfigAdaptive thinking = ThinkingConfigAdaptive.builder()
      .display(ThinkingConfigAdaptive.Display.SUMMARIZED)
      .build();
  ```

  ```php PHP
  $thinking = ['type' => 'adaptive', 'display' => 'summarized'];
  ```

  ```ruby Ruby
  thinking = {
    type: "adaptive",
    display: "summarized"
  }
  ```

  ```rust Rust
  let thinking = ThinkingConfigAdaptive::new().display(ThinkingDisplayMode::Summarized);
  ```
</CodeGroup>

Render each `text` block and each non-empty `thinking` block in order. Use the summaries only for display, because they aren’t the model’s original wording. You can also [prompt for progress updates](https://platform.claude.com/docs/en/build-with-claude/prompt-engineering/prompting-claude-opus-5-6#user-facing-progress-updates).

</Where>

### Editing earlier turns returns an error by default

On Claude Opus 5.6, [conversations need to be append-only](https://platform.claude.com/docs/en/models/opus-5-6/whats-new-opus-5-6#editing-earlier-turns). When you send a thinking block back, the API checks that the `system` (ruby: `system_`; csharp, go: `System`) prompt, `tools` (csharp, go: `Tools`), and messages before it haven’t changed. By default, a request that fails this [prefix check](https://platform.claude.com/docs/en/build-with-claude/preserved-thinking/prefix-checks#prefix-check) returns a [“bound to a different conversation” 400 error](https://platform.claude.com/docs/en/api/errors#thinking-block-conversation-mismatch). <Where from-model="opus-5-5 sonnet-5-5" label="Claude Opus 5.5 or Claude Sonnet 5.5">On your current model, the same request [might return no error](https://platform.claude.com/docs/en/build-with-claude/preserved-thinking/prefix-checks#possible-400-error).</Where> <Where from-model="opus-5 opus-4-8 opus-4-7 opus-4-6 opus-4-5 opus-4-1 sonnet-5" label="Claude Opus 5 or Claude Opus 4.8 or Claude Opus 4.7 or Claude Opus 4.6 or Claude Opus 4.5 or Claude Opus 4.1 or Claude Sonnet 5">The check doesn’t run on your current model.</Where> <Where from-model="sonnet-5-6" label="Claude Sonnet 5.6">Your current model has the same rule. Keep earlier turns unchanged when a conversation switches models, too.</Where>

If a product such as the Claude Agent SDK manages your history, find out [whether the check affects you](https://platform.claude.com/docs/en/build-with-claude/preserved-thinking/prefix-checks#who-is-affected).

<Where from-model="opus-5-5 opus-5 opus-4-8 opus-4-7 opus-4-6 opus-4-5 opus-4-1 sonnet-5-5 sonnet-5" label="Claude Opus 5.5 or Claude Opus 5 or Claude Opus 4.8 or Claude Opus 4.7 or Claude Opus 4.6 or Claude Opus 4.5 or Claude Opus 4.1 or Claude Sonnet 5.5 or Claude Sonnet 5">

To prepare your code:

1. **Find the edits.** Compare your code with the [table of common edits](https://platform.claude.com/docs/en/build-with-claude/preserved-thinking/prefix-checks#what-to-check).

2. **Replace each edit.** Use its [append-only pattern](https://platform.claude.com/docs/en/build-with-claude/preserved-thinking/change-tools-or-instructions). These two common patterns also keep your [prompt cache](https://platform.claude.com/docs/en/build-with-claude/prompt-caching) hits:

   * **Instructions:** On a [supported platform](https://platform.claude.com/docs/en/build-with-claude/mid-conversation-system-messages#feature-availability), append a [`role: "system"` message](https://platform.claude.com/docs/en/build-with-claude/mid-conversation-system-messages). <Where from-model="opus-4-7 opus-4-6 opus-4-5 opus-4-1 sonnet-5" label="Claude Opus 4.7 or Claude Opus 4.6 or Claude Opus 4.5 or Claude Opus 4.1 or Claude Sonnet 5">Your current model doesn’t support these messages, so make this change when you switch.</Where>
   * **Tools (beta):** Add or remove tools in a system message, and send the [beta header for your platform](https://platform.claude.com/docs/en/build-with-claude/mid-conversation-system-messages#mid-conversation-tool-changes).

3. **Send every thinking block back in its original position.** Include empty blocks and [progress updates](https://platform.claude.com/docs/en/build-with-claude/thinking/progress-updates), the `thinking` blocks that hold text between tool calls.

4. **Pin MCP tool lists (beta).** If you use the MCP connector without a [pinned list](https://platform.claude.com/docs/en/agents-and-tools/mcp-connector#pin-mcp-tool-list), a change to a server’s tools can fail the check.

5. **Test for edits you missed.** Run the [prefix check test](https://platform.claude.com/docs/en/build-with-claude/preserved-thinking/fix-bound-to-a-different-conversation#how-to-tell-whether-your-integration-is-impacted) on Claude Opus 5.6. <Where from-model="opus-5-5" label="Claude Opus 5.5">You can start on Claude Opus 5.5, but that run doesn’t cover progress updates or MCP tool lists.</Where>

</Where>

A [Message Batches item](https://platform.claude.com/docs/en/build-with-claude/preserved-thinking/fix-bound-to-a-different-conversation#batches) that fails the check gets no error by default, and the API can drop the failing blocks instead.

#### If you can’t avoid an edit

A running conversation might already have an edit or need one that this guide asks for, such as a changed tool definition. <Where from-model="opus-5-5 sonnet-5-5 sonnet-5-6" label="Claude Opus 5.5 or Claude Sonnet 5.5 or Claude Sonnet 5.6">The check also covers thinking blocks from before the switch.</Where> <Where from-model="opus-5 opus-4-8 opus-4-7 opus-4-6 opus-4-5 opus-4-1 sonnet-5" label="Claude Opus 5 or Claude Opus 4.8 or Claude Opus 4.7 or Claude Opus 4.6 or Claude Opus 4.5 or Claude Opus 4.1 or Claude Sonnet 5">An edit can fail the check only if the conversation already has blocks from a [model with preserved thinking](https://platform.claude.com/docs/en/build-with-claude/preserved-thinking/prefix-checks#outcomes), such as Claude Opus 5.6.</Where> If the check would fail, either finish the conversation on your current model without this guide’s changes, or have the API drop the failing blocks.

To drop them, change each of the conversation’s remaining requests. Send the header `anthropic-beta: thinking-binding-controls-2026-08-01`, and add `block_binding` to the `thinking` field, next to any `display` setting:

```json
{
  "thinking": {
    "type": "adaptive",
    "block_binding": { "prefix_mismatch_behavior": "drop_block" }
  }
}
```

The request then succeeds without the reasoning in those blocks. Treat `"drop_block"` as a stopgap, because [dropping blocks can raise output tokens](https://platform.claude.com/docs/en/build-with-claude/preserved-thinking/fix-bound-to-a-different-conversation#drop-block-cost).

<Where from-model="opus-5 opus-4-8 opus-4-7 opus-4-6 opus-4-5 opus-4-1 sonnet-5" label="Claude Opus 5 or Claude Opus 4.8 or Claude Opus 4.7 or Claude Opus 4.6 or Claude Opus 4.5 or Claude Opus 4.1 or Claude Sonnet 5">

### Forced tool use is not supported

The `tool_choice` (java, php: `toolChoice`; csharp, go: `ToolChoice`) types `any` and `tool` return a 400 error, including on the token counting endpoint:

```text wrap
tool_choice: type "tool" and "any" are not supported for this model.
```

Use `auto` with [strict tool use](https://platform.claude.com/docs/en/agents-and-tools/tool-use/strict-tool-use) or [structured outputs](https://platform.claude.com/docs/en/build-with-claude/structured-outputs), and say in the prompt when the tool applies. The model might not call the tool, so handle a response that has no `tool_use` block.

Before, on a model such as Claude Opus 5:

<CodeGroup>
  ```bash cURL
  curl https://api.anthropic.com/v1/messages \
    -H "Authorization: Bearer $(ant auth print-credentials --access-token)" \
    -H "anthropic-version: 2026-10-21" \
    -H "content-type: application/json" \
    -d '{
      "model": "claude-opus-5",
      "max_tokens": 1024,
      "tools": [{
        "name": "get_weather",
        "description": "Get the current weather in a given location",
        "input_schema": {
          "type": "object",
          "properties": {
            "location": {
              "type": "string",
              "description": "The city and state, e.g. San Francisco, CA"
            }
          },
          "required": ["location"],
          "additionalProperties": false
        }
      }],
      "tool_choice": {"type": "tool", "name": "get_weather"},
      "messages": [{"role": "user", "content": "What is the weather in Paris?"}]
    }'
  ```

  ```bash CLI
  ant messages create <<'YAML'
  model: claude-opus-5
  max_tokens: 1024
  tools:
    - name: get_weather
      description: Get the current weather in a given location
      input_schema:
        type: object
        properties:
          location:
            type: string
            description: The city and state, e.g. San Francisco, CA
        required: [location]
        additionalProperties: false
  tool_choice:
    type: tool
    name: get_weather
  messages:
    - role: user
      content: What is the weather in Paris?
  YAML
  ```

  ```python Python
  client.messages.create(
      model="claude-opus-5",
      max_tokens=1024,
      tools=tools,
      tool_choice={"type": "tool", "name": "get_weather"},
      messages=[{"role": "user", "content": "What is the weather in Paris?"}],
  )
  ```

  ```typescript TypeScript
  await client.messages.create({
    model: "claude-opus-5",
    max_tokens: 1024,
    tools,
    tool_choice: { type: "tool", name: "get_weather" },
    messages: [{ role: "user", content: "What is the weather in Paris?" }]
  });
  ```

  ```csharp C#
  await client.Messages.Create(new MessageCreateParams
  {
      Model = Model.ClaudeOpus5,
      MaxTokens = 1024,
      Tools = [.. tools],
      ToolChoice = new ToolChoiceTool { Name = "get_weather" },
      Messages = [new UserMessageParam { Content = "What is the weather in Paris?" }],
  });
  ```

  ```go Go
  client.Messages.New(context.TODO(), anthropic.MessageNewParams{
  	Model:      anthropic.ModelClaudeOpus5,
  	MaxTokens:  1024,
  	Tools:      tools,
  	ToolChoice: anthropic.ToolChoiceParamOfTool("get_weather"),
  	Messages: []anthropic.MessageParam{
  		anthropic.NewUserMessage(anthropic.NewTextBlock("What is the weather in Paris?")),
  	},
  })
  ```

  ```java Java
  MessageCreateParams params = MessageCreateParams.builder()
      .model(Model.CLAUDE_OPUS_5)
      .maxTokens(1024L)
      .tools(tools)
      .toolChoice(ToolChoiceTool.of("get_weather"))
      .addUserMessage("What is the weather in Paris?")
      .build();

  client.messages().create(params);
  ```

  ```php PHP
  $client->messages->create(
      model: Model::CLAUDE_OPUS_5,
      maxTokens: 1024,
      tools: $tools,
      toolChoice: ToolChoiceTool::with(name: 'get_weather'),
      messages: [['role' => 'user', 'content' => 'What is the weather in Paris?']],
  );
  ```

  ```ruby Ruby
  client.messages.create(
    model: Anthropic::Model::CLAUDE_OPUS_5,
    max_tokens: 1024,
    tools: tools,
    tool_choice: Anthropic::ToolChoiceTool.new(name: "get_weather"),
    messages: [{ role: "user", content: "What is the weather in Paris?" }]
  )
  ```

  ```rust Rust
  let params = MessageCreateParams::builder()
      .model(Model::ClaudeOpus5)
      .max_tokens(1024)
      .tools(tools)
      .tool_choice(ToolChoice::tool("get_weather"))
      .messages([MessageParam::user("What is the weather in Paris?")])
      .build();
  client.messages().create(params).await?;
  ```
</CodeGroup>

After, on Claude Opus 5.6:

<CodeGroup>
  ```bash cURL
  # turn on strict tool use
  curl https://api.anthropic.com/v1/messages \
    -H "Authorization: Bearer $(ant auth print-credentials --access-token)" \
    -H "anthropic-version: 2026-10-21" \
    -H "content-type: application/json" \
    -d '{
      "model": "claude-opus-5-6",
      "max_tokens": 1024,
      "tools": [{
        "name": "get_weather",
        "description": "Get the current weather in a given location",
        "input_schema": {
          "type": "object",
          "properties": {
            "location": {
              "type": "string",
              "description": "The city and state, e.g. San Francisco, CA"
            }
          },
          "required": ["location"],
          "additionalProperties": false
        },
        "strict": true
      }],
      "tool_choice": {"type": "auto"},
      "messages": [{
        "role": "user",
        "content": "What is the weather in Paris? Use the get_weather tool."
      }]
    }'
  ```

  ```bash CLI
  ant messages create <<'YAML'
  model: claude-opus-5-6
  max_tokens: 1024
  tools:
    - name: get_weather
      description: Get the current weather in a given location
      input_schema:
        type: object
        properties:
          location:
            type: string
            description: The city and state, e.g. San Francisco, CA
        required: [location]
        additionalProperties: false
      # turn on strict tool use
      strict: true
  tool_choice:
    type: auto
  messages:
    - role: user
      content: What is the weather in Paris? Use the get_weather tool.
  YAML
  ```

  ```python Python
  client.messages.create(
      model="claude-opus-5-6",
      max_tokens=1024,
      # turn on strict tool use
      tools=[{**tool, "strict": True} for tool in tools],
      tool_choice={"type": "auto"},
      messages=[
          {
              "role": "user",
              "content": "What is the weather in Paris? Use the get_weather tool.",
          }
      ],
  )
  ```

  ```typescript TypeScript
  await client.messages.create({
    model: "claude-opus-5-6",
    max_tokens: 1024,
    // turn on strict tool use
    tools: tools.map((tool) => ({ ...tool, strict: true })),
    tool_choice: { type: "auto" },
    messages: [
      {
        role: "user",
        content: "What is the weather in Paris? Use the get_weather tool."
      }
    ]
  });
  ```

  ```csharp C#
  await client.Messages.Create(new MessageCreateParams
  {
      Model = Model.ClaudeOpus5_6,
      MaxTokens = 1024,
      // turn on strict tool use
      Tools = [.. tools.Select(tool => tool with { Strict = true })],
      ToolChoice = new ToolChoiceAuto(),
      Messages =
      [
          new UserMessageParam { Content = "What is the weather in Paris? Use the get_weather tool." },
      ],
  });
  ```

  ```go Go
  // turn on strict tool use
  var strictTools []anthropic.ToolUnionParam
  for _, tool := range tools {
  	strictTool := *tool.OfTool
  	strictTool.Strict = anthropic.Bool(true)
  	strictTools = append(strictTools, anthropic.ToolUnionParam{OfTool: &strictTool})
  }
  client.Messages.New(context.TODO(), anthropic.MessageNewParams{
  	Model:      anthropic.ModelClaudeOpus5_6,
  	MaxTokens:  1024,
  	Tools:      strictTools,
  	ToolChoice: anthropic.ToolChoiceUnionParam{OfAuto: &anthropic.ToolChoiceAutoParam{}},
  	Messages: []anthropic.MessageParam{
  		anthropic.NewUserMessage(
  			anthropic.NewTextBlock("What is the weather in Paris? Use the get_weather tool."),
  		),
  	},
  })
  ```

  ```java Java
  MessageCreateParams params = MessageCreateParams.builder()
      .model(Model.CLAUDE_OPUS_5_6)
      .maxTokens(1024L)
      // turn on strict tool use
      .tools(tools.stream()
          .map(tool -> tool.tool()
              .map(customTool -> customTool.toBuilder()
                  .strict(true)
                  .build())
              .map(ToolUnion::ofTool)
              .orElse(tool))
          .toList())
      .toolChoice(ToolChoiceAuto.builder().build())
      .addUserMessage("What is the weather in Paris? Use the get_weather tool.")
      .build();

  client.messages().create(params);
  ```

  ```php PHP
  $client->messages->create(
      model: Model::CLAUDE_OPUS_5_6,
      maxTokens: 1024,
      // turn on strict tool use
      tools: array_map(fn (Tool $tool) => $tool->withStrict(true), $tools),
      toolChoice: ToolChoiceAuto::with(),
      messages: [
          [
              'role' => 'user',
              'content' => 'What is the weather in Paris? Use the get_weather tool.',
          ],
      ],
  );
  ```

  ```ruby Ruby
  client.messages.create(
    model: Anthropic::Model::CLAUDE_OPUS_5_6,
    max_tokens: 1024,
    # turn on strict tool use
    tools: tools.map { |tool| tool.merge(strict: true) },
    tool_choice: Anthropic::ToolChoiceAuto.new,
    messages: [
      { role: "user", content: "What is the weather in Paris? Use the get_weather tool." }
    ]
  )
  ```

  ```rust Rust
  let question = MessageParam::user("What is the weather in Paris? Use the get_weather tool.");
  let params = MessageCreateParams::builder()
      .model(Model::ClaudeOpus5_6)
      .max_tokens(1024)
      // turn on strict tool use
      .tools(tools.map(|tool| tool.strict(true)))
      .tool_choice(ToolChoice::auto())
      .messages([question])
      .build();
  client.messages().create(params).await?;
  ```
</CodeGroup>

This example makes every tool strict. In your code, add `strict: true` only to custom tools whose `input_schema` (java, php: `inputSchema`; csharp, go: `InputSchema`) fits the [JSON Schema limitations](https://platform.claude.com/docs/en/build-with-claude/structured-outputs/schema-rules#json-schema-limitations). For example, every object must set `additionalProperties: false`. With strict tools, also [handle output that fails your schema](https://platform.claude.com/docs/en/models/opus-5-6/migration-guide#schema-checks) and [remove nonstandard schema keywords](https://platform.claude.com/docs/en/models/opus-5-6/migration-guide#schema-keywords).

</Where>

<Where from-model="opus-4-6 opus-4-5 opus-4-1" label="Claude Opus 4.6 or Claude Opus 4.5 or Claude Opus 4.1">

### Sampling parameters return an error

Sending `temperature`, `top_p`, or `top_k` [can return a 400 error](https://platform.claude.com/docs/en/build-with-claude/thinking/reference/configuration#sampling-parameters), even at the default value. Omit them, and use prompting to guide the model’s behavior.

</Where>

<Where from-model="opus-4-5 opus-4-1" label="Claude Opus 4.5 or Claude Opus 4.1">

### Prefill returns an error

A request that ends with a prefilled assistant turn returns a 400 error. Use [structured outputs](https://platform.claude.com/docs/en/build-with-claude/structured-outputs) or system prompt instructions instead.

</Where>

<Where from-model="opus-5-5 opus-5 opus-4-8 opus-4-7 opus-4-6 opus-4-5 opus-4-1 sonnet-5-5 sonnet-5" label="Claude Opus 5.5 or Claude Opus 5 or Claude Opus 4.8 or Claude Opus 4.7 or Claude Opus 4.6 or Claude Opus 4.5 or Claude Opus 4.1 or Claude Sonnet 5.5 or Claude Sonnet 5">

### Structured outputs have a new stop reason for rare schema mismatches

A response that doesn’t match your schema can have the stop reason `schema_enforcement_failed`, which your current model doesn’t return. Amazon Bedrock returns an error instead. This applies to [structured outputs](https://platform.claude.com/docs/en/build-with-claude/structured-outputs) and [strict tool use](https://platform.claude.com/docs/en/agents-and-tools/tool-use/strict-tool-use). To learn more, see [Troubleshooting structured outputs](https://platform.claude.com/docs/en/build-with-claude/structured-outputs/troubleshooting#schema-enforcement-failed).

Move to the [latest version of your SDK](https://platform.claude.com/docs/en/cli-sdks-libraries/overview#latest-versions), and update the code that reads responses:

* **Check the stop reason first:** Use a JSON output only at `end_turn`, and run tool calls only at `tool_use`.
* **Handle `schema_enforcement_failed`:** Discard the response, and retry a limited number of times.
* **Read a JSON output from the last `text` block:** An earlier block can hold unfinished JSON.
* **Read values by key:** Optional fields, and all fields of a strict tool’s input, can come in any order.
* **Catch parse errors:** In Python and TypeScript, `client.messages.parse()` can raise a JSON error.

Then, update your requests:

* **Allow for missing values:** If the schema requires a value that your source text lacks, the model can make one up or fail to match the schema. A retry might not help, so make the field optional or allow `null`. If your prompt asks for `null`, the schema must allow it.
* **Leave room in `max_tokens` (java, php: `maxTokens`; csharp, go: `MaxTokens`):** A response can use more output tokens than it returns. Allow about twice the output that you expect, including thinking.
* **Retry 429 and 529 errors:** The API can return them when it [compiles a JSON output schema](https://platform.claude.com/docs/en/build-with-claude/structured-outputs/schema-rules#schema-compilation).

If you stream, make two more changes:

* **Raise short idle timeouts:** Output arrives in larger pieces, with up to 30 seconds between events.
* **Discard unfinished tool calls:** If a call has no `content_block_stop` event, don’t run it or send it back. That stream can end with an `error` event.

### Most nonstandard schema keywords return an error

With structured outputs or strict tool use, most [keywords that aren’t part of JSON Schema](https://platform.claude.com/docs/en/models/opus-5-6/whats-new-opus-5-6#schema-keywords) return a 400 error. Remove them, and replace `nullable` with an `anyOf` that lists the original schema and `{"type": "null"}`. Changing a tool’s schema [counts as an edit](https://platform.claude.com/docs/en/models/opus-5-6/migration-guide#keep-earlier-turns-unchanged), so do it in new conversations if you can.

The other [JSON Schema limitations](https://platform.claude.com/docs/en/build-with-claude/structured-outputs/schema-rules#json-schema-limitations) still apply, but the [complexity limits](https://platform.claude.com/docs/en/build-with-claude/structured-outputs/schema-rules#explicit-limits) are higher than on Claude 5.5 and earlier models. A request can have 256 strict tools instead of 20, and the limits on optional and union-type parameters don’t apply.

</Where>

<Where from-model="opus-4-5 opus-4-1" label="Claude Opus 4.5 or Claude Opus 4.1">

### The `output_format` parameter can return an error

The `output_format` parameter for structured outputs is deprecated. Move its value to `output_config.format` (ruby: `output_config.format_`; java, php: `outputConfig.format`; csharp, go: `OutputConfig.Format`). Whether the deprecated parameter fails depends on how you send it:

* **In the request body:** The API returns a 400 error unless you add the `structured-outputs-2025-11-13` beta header.
* **As a schema dictionary in the Python SDK (v1.0 and later):** The SDK raises a `TypeError`.
* **As a Pydantic model passed to `parse()` or `stream()`:** It works with no change and no beta header, because the SDK sends it as `output_config`.

</Where>

<Where from-model="opus-5 opus-4-8 opus-4-7 opus-4-6 opus-4-5 opus-4-1 sonnet-5" label="Claude Opus 5 or Claude Opus 4.8 or Claude Opus 4.7 or Claude Opus 4.6 or Claude Opus 4.5 or Claude Opus 4.1 or Claude Sonnet 5">

### Computer use requires the toolset

Claude Opus 5.6 supports [computer use](https://platform.claude.com/docs/en/agents-and-tools/tool-use/computer-use-tool) through the `computer_toolset_20260801` toolset. Any earlier version, such as `computer_20251124` or `computer_20250124`, returns a 400 error. On the Claude API, the message starts with `'claude-opus-5-6' does not support tool types:` and names the rejected type.

To move to the toolset:

1. Drop the earlier version’s beta header, and send the `computer_toolset_20260801` entry with no `name` (csharp, go: `Name`) or display dimensions. The following examples show this step on the Claude API.
2. In your agent loop, handle every `tool_use` block in a turn, because Claude can send several actions at once.
3. Read the action from each block’s `name` (csharp, go: `Name`), not from `input.action`.
4. Echo each block’s `toolset_name` (java, php: `toolsetName`; csharp, go: `ToolsetName`) on the matching result.
5. Make the remaining changes in [Migrate from `computer_20251124`](https://platform.claude.com/docs/en/agents-and-tools/tool-use/computer-use-tool#migrate-from-computer-20251124).

Before, on a model such as Claude Opus 5:

<CodeGroup>
  ```bash cURL
  curl https://api.anthropic.com/v1/messages \
    -H "Authorization: Bearer $(ant auth print-credentials --access-token)" \
    -H "anthropic-version: 2026-10-21" \
    -H "anthropic-beta: computer-use-2025-11-24" \
    -H "content-type: application/json" \
    -d '{
      "model": "claude-opus-5",
      "max_tokens": 4096,
      "tools": [{
        "type": "computer_20251124",
        "name": "computer",
        "display_width_px": 1024,
        "display_height_px": 768
      }],
      "messages": [{"role": "user", "content": "Open the display settings."}]
    }'
  ```

  ```bash CLI
  ant beta:messages create --beta computer-use-2025-11-24 <<'YAML'
  model: claude-opus-5
  max_tokens: 4096
  tools:
    - type: computer_20251124
      name: computer
      display_width_px: 1024
      display_height_px: 768
  messages:
    - role: user
      content: Open the display settings.
  YAML
  ```

  ```python Python
  client.beta.messages.create(
      model="claude-opus-5",
      max_tokens=4096,
      betas=["computer-use-2025-11-24"],
      tools=[
          {
              "type": "computer_20251124",
              "name": "computer",
              "display_width_px": 1024,
              "display_height_px": 768,
          }
      ],
      messages=[{"role": "user", "content": "Open the display settings."}],
  )
  ```

  ```typescript TypeScript
  await client.beta.messages.create({
    model: "claude-opus-5",
    max_tokens: 4096,
    betas: ["computer-use-2025-11-24"],
    tools: [
      {
        type: "computer_20251124",
        name: "computer",
        display_width_px: 1024,
        display_height_px: 768
      }
    ],
    messages: [{ role: "user", content: "Open the display settings." }]
  });
  ```

  ```csharp C#
  await client.Beta.Messages.Create(new MessageCreateParams
  {
      Model = Model.ClaudeOpus5,
      MaxTokens = 4096,
      Betas = [AnthropicBeta.ComputerUse2025_11_24],
      Tools =
      [
          new BetaToolComputerUse20251124
          {
              DisplayWidthPx = 1024,
              DisplayHeightPx = 768,
          },
      ],
      Messages = [new BetaUserMessageParam { Content = "Open the display settings." }],
  });
  ```

  ```go Go
  client.Beta.Messages.New(context.TODO(), anthropic.BetaMessageNewParams{
  	Model:     anthropic.ModelClaudeOpus5,
  	MaxTokens: 4096,
  	Betas:     []anthropic.AnthropicBeta{anthropic.AnthropicBetaComputerUse2025_11_24},
  	Tools: []anthropic.BetaToolUnionParam{
  		{OfComputerUseTool20251124: &anthropic.BetaToolComputerUse20251124Param{
  			DisplayWidthPx:  1024,
  			DisplayHeightPx: 768,
  		}},
  	},
  	Messages: []anthropic.BetaMessageParam{
  		anthropic.NewBetaUserMessage(anthropic.NewBetaTextBlock("Open the display settings.")),
  	},
  })
  ```

  ```java Java
  MessageCreateParams params = MessageCreateParams.builder()
      .model(Model.CLAUDE_OPUS_5)
      .maxTokens(4096L)
      .addBeta(AnthropicBeta.COMPUTER_USE_2025_11_24)
      .addTool(BetaToolComputerUse20251124.builder()
          .displayWidthPx(1024L)
          .displayHeightPx(768L)
          .build())
      .addUserMessage("Open the display settings.")
      .build();

  client.beta().messages().create(params);
  ```

  ```php PHP
  $client->beta->messages->create(
      model: Model::CLAUDE_OPUS_5,
      maxTokens: 4096,
      betas: [AnthropicBeta::COMPUTER_USE_2025_11_24],
      tools: [
          BetaToolComputerUse20251124::with(
              displayWidthPx: 1024,
              displayHeightPx: 768,
          ),
      ],
      messages: [['role' => 'user', 'content' => 'Open the display settings.']],
  );
  ```

  ```ruby Ruby
  client.beta.messages.create(
    model: Anthropic::Model::CLAUDE_OPUS_5,
    max_tokens: 4096,
    betas: [Anthropic::AnthropicBeta::COMPUTER_USE_2025_11_24],
    tools: [
      Anthropic::Beta::BetaToolComputerUse20251124.new(
        name: :computer,
        display_width_px: 1024,
        display_height_px: 768
      )
    ],
    messages: [{ role: "user", content: "Open the display settings." }]
  )
  ```

  ```rust Rust
  let computer = BetaToolComputerUse20251124::builder()
      .display_width_px(1024)
      .display_height_px(768)
      .build();
  let params = MessageCreateParams::builder()
      .model(Model::ClaudeOpus5)
      .max_tokens(4096)
      .add_beta(AnthropicBeta::ComputerUse2025_11_24)
      .add_tool(computer)
      .messages([BetaMessageParam::user("Open the display settings.")])
      .build();
  client.beta().messages().create(params).await?;
  ```
</CodeGroup>

After, on Claude Opus 5.6:

<CodeGroup>
  ```bash cURL
  # no beta header; the toolset entry takes no name or display size
  curl https://api.anthropic.com/v1/messages \
    -H "Authorization: Bearer $(ant auth print-credentials --access-token)" \
    -H "anthropic-version: 2026-10-21" \
    -H "content-type: application/json" \
    -d '{
      "model": "claude-opus-5-6",
      "max_tokens": 4096,
      "tools": [{"type": "computer_toolset_20260801"}],
      "messages": [{"role": "user", "content": "Open the display settings."}]
    }'
  ```

  ```bash CLI
  # no beta header; the toolset entry takes no name or display size
  ant messages create \
    --model claude-opus-5-6 \
    --max-tokens 4096 \
    --tool '{type: computer_toolset_20260801}' \
    --message '{role: user, content: "Open the display settings."}'
  ```

  ```python Python
  client.messages.create(
      model="claude-opus-5-6",
      max_tokens=4096,
      # no beta header; the toolset entry takes no name or display size
      tools=[{"type": "computer_toolset_20260801"}],
      messages=[{"role": "user", "content": "Open the display settings."}],
  )
  ```

  ```typescript TypeScript
  await client.messages.create({
    model: "claude-opus-5-6",
    max_tokens: 4096,
    // no beta header; the toolset entry takes no name or display size
    tools: [{ type: "computer_toolset_20260801" }],
    messages: [{ role: "user", content: "Open the display settings." }]
  });
  ```

  ```csharp C#
  await client.Messages.Create(new MessageCreateParams
  {
      Model = Model.ClaudeOpus5_6,
      MaxTokens = 4096,
      // no beta header; the toolset entry takes no name or display size
      Tools = [new ComputerToolset20260801()],
      Messages = [new UserMessageParam { Content = "Open the display settings." }],
  });
  ```

  ```go Go
  client.Messages.New(context.TODO(), anthropic.MessageNewParams{
  	Model:     anthropic.ModelClaudeOpus5_6,
  	MaxTokens: 4096,
  	// no beta header; the toolset entry takes no name or display size
  	Tools: []anthropic.ToolUnionParam{
  		{OfComputerToolset20260801: &anthropic.ComputerToolset20260801Param{}},
  	},
  	Messages: []anthropic.MessageParam{
  		anthropic.NewUserMessage(anthropic.NewTextBlock("Open the display settings.")),
  	},
  })
  ```

  ```java Java
  MessageCreateParams params = MessageCreateParams.builder()
      .model(Model.CLAUDE_OPUS_5_6)
      .maxTokens(4096L)
      // no beta header; the toolset entry takes no name or display size
      .addTool(ComputerToolset20260801.builder().build())
      .addUserMessage("Open the display settings.")
      .build();

  client.messages().create(params);
  ```

  ```php PHP
  $client->messages->create(
      model: Model::CLAUDE_OPUS_5_6,
      maxTokens: 4096,
      // no beta header; the toolset entry takes no name or display size
      tools: [ComputerToolset20260801::with()],
      messages: [['role' => 'user', 'content' => 'Open the display settings.']],
  );
  ```

  ```ruby Ruby
  client.messages.create(
    model: Anthropic::Model::CLAUDE_OPUS_5_6,
    max_tokens: 4096,
    # no beta header; the toolset entry takes no name or display size
    tools: [Anthropic::ComputerToolset20260801.new],
    messages: [{ role: "user", content: "Open the display settings." }]
  )
  ```

  ```rust Rust
  let params = MessageCreateParams::builder()
      .model(Model::ClaudeOpus5_6)
      .max_tokens(4096)
      // no beta header; the toolset entry takes no name or display size
      .add_tool(ComputerToolset20260801::new())
      .messages([MessageParam::user("Open the display settings.")])
      .build();
  client.messages().create(params).await?;
  ```
</CodeGroup>

</Where>

<Where from-model="opus-5-5 sonnet-5-5" label="Claude Opus 5.5 or Claude Sonnet 5.5">

### Computer use on Amazon Bedrock requires the toolset

On Amazon Bedrock, Claude Opus 5.6 [rejects the `computer_20251124` tool](https://platform.claude.com/docs/en/models/opus-5-6/whats-new-opus-5-6#computer-use-toolset) with a 400 error, although your current model accepts it. To [move to the toolset](https://platform.claude.com/docs/en/agents-and-tools/tool-use/computer-use-tool#migrate-from-computer-20251124), declare `computer_toolset_20260801`, drop the earlier version’s beta header, and update your agent loop.

</Where>

<Where from-model="opus-4-1" label="Claude Opus 4.1">

### Earlier tool versions need an update

Claude Opus 5.6 accepts only the `text_editor_20250728` version of the [text editor tool](https://platform.claude.com/docs/en/agents-and-tools/tool-use/text-editor-tool). Declare it with the name `str_replace_based_edit_tool`, and remove any code that uses the `undo_edit` command:

<CodeGroup exclude="shell:cURL, shell:CLI">
  <CodeGroupItem language="cURL">
    In the request body, replace the text editor’s `tools` entry with `{"type": "text_editor_20250728", "name": "str_replace_based_edit_tool"}`.
  </CodeGroupItem>

  <CodeGroupItem language="CLI">
    In the request body, replace the text editor’s `tools` entry with `{"type": "text_editor_20250728", "name": "str_replace_based_edit_tool"}`.
  </CodeGroupItem>

  ```python Python
  # Before
  tools = [{"type": "text_editor_20250124", "name": "str_replace_editor"}]

  # After
  tools = [{"type": "text_editor_20250728", "name": "str_replace_based_edit_tool"}]
  ```

  ```typescript TypeScript
  // Before
  const legacyTools = [{ type: "text_editor_20250124", name: "str_replace_editor" }];

  // After
  const tools = [{ type: "text_editor_20250728", name: "str_replace_based_edit_tool" }];
  ```

  ```csharp C#
  var parameters = new MessageCreateParams
  {
      // Before: {"type": "text_editor_20250124", "name": "str_replace_editor"}
      // After:
      Tools = [new ToolTextEditor20250728()],
      // ...
  };
  ```

  ```go Go
  params := anthropic.MessageNewParams{
  	// Before: {"type": "text_editor_20250124", "name": "str_replace_editor"}
  	// After:
  	Tools: []anthropic.ToolUnionParam{
  		{OfTextEditor20250728: &anthropic.ToolTextEditor20250728Param{}},
  	},
  	// ...
  }
  ```

  ```java Java
  MessageCreateParams params = MessageCreateParams.builder()
      // Before: {"type": "text_editor_20250124", "name": "str_replace_editor"}
      // After:
      .addTool(ToolTextEditor20250728.builder().build())
      // ...
      .build();
  ```

  ```php PHP
  $message = $client->messages->create(
      // Before: ['type' => 'text_editor_20250124', 'name' => 'str_replace_editor']
      // After:
      tools: [new ToolTextEditor20250728()],
      // ...
  );
  ```

  ```ruby Ruby
  # Before
  legacy_tools = [{ type: "text_editor_20250124", name: "str_replace_editor" }]

  # After
  tools = [{ type: "text_editor_20250728", name: "str_replace_based_edit_tool" }]
  ```

  ```rust Rust
  // Before
  let tools = [ToolTextEditor20250124::new()];

  // After
  let tools = [ToolTextEditor20250728::new()];
  ```
</CodeGroup>

If you use `code_execution_20250522`, consider [upgrading to `code_execution_20260521`](https://platform.claude.com/docs/en/agents-and-tools/tool-use/code-execution-tool#upgrade-to-latest-tool-version) too.

</Where>

<Where from-model="opus-5-5 opus-5 opus-4-8 opus-4-7 opus-4-6 opus-4-5 opus-4-1 sonnet-5-5 sonnet-5" label="Claude Opus 5.5 or Claude Opus 5 or Claude Opus 4.8 or Claude Opus 4.7 or Claude Opus 4.6 or Claude Opus 4.5 or Claude Opus 4.1 or Claude Sonnet 5.5 or Claude Sonnet 5">

### Some MCP server names return an error

With the [MCP connector](https://platform.claude.com/docs/en/agents-and-tools/mcp-connector), Claude Opus 5.6 [rejects some server names](https://platform.claude.com/docs/en/models/opus-5-6/whats-new-opus-5-6#mcp-server-names), such as `localhost:8080`, which contains a colon. Short names made of ASCII letters, digits, hyphens, and underscores, such as `example-mcp`, need no change.

To check any other name, send a test request. If it fails, the 400 error gives the naming rules. To fix a rejected name:

* **In new conversations:** Rename the server in `mcp_servers` (java, php: `mcpServers`; csharp: `McpServers`; go: `MCPServers`) and `tools` (csharp, go: `Tools`).
* **In a running conversation:** Also rename it in the `server_name` (java, php: `serverName`; csharp, go: `ServerName`) of each `mcp_tool_use` block that you send back. That edits earlier turns, so you might need to [drop the failing blocks](https://platform.claude.com/docs/en/models/opus-5-6/migration-guide#drop-failing-blocks).

</Where>

<Where from-model="opus-5-5 opus-5 opus-4-6" label="Claude Opus 5.5 or Claude Opus 5 or Claude Opus 4.6">

### Fast mode requests can return an error

If [fast mode](https://platform.claude.com/docs/en/build-with-claude/fast-mode) isn’t available for your Claude Opus 5.6 request, [`speed: "fast"` returns an error](https://platform.claude.com/docs/en/models/opus-5-6/whats-new-opus-5-6#fast-mode). Before you switch, [check where fast mode is available](https://platform.claude.com/docs/en/build-with-claude/fast-mode#feature-availability). Claude Opus 5.6 has it on Claude Models on Google Cloud (Anthropic managed) and Claude Models on Google Cloud (Google managed).

<Where from-model="opus-5-5 opus-5" label="Claude Opus 5.5 or Claude Opus 5">

Where it isn’t available, use Claude Opus 5.5 or move the request to standard speed:

</Where>

<Where from-model="opus-4-6" label="Claude Opus 4.6">

Your code might still send `speed: "fast"`, because Claude Opus 4.6 can accept it and run at standard speed. [Where Claude Opus 5.6 has fast mode](https://platform.claude.com/docs/en/build-with-claude/fast-mode#feature-availability), those requests are billed at premium prices. To stay at standard speed:

</Where>

* **Messages API:** Remove `speed` (csharp, go: `Speed`), and the `fast-mode-2026-02-01` beta header if you send it.
* **Claude Managed Agents:** Remove `speed` (csharp, go: `Speed`) from the agent’s `model` (csharp, go: `Model`) object.

<Where from-model="opus-5-5" label="Claude Opus 5.5">

Before, on Claude Opus 5.5:

```json
{
  "model": "claude-opus-5-5",
  "max_tokens": 4096,
  "speed": "fast",
  "messages": [{ "role": "user", "content": "..." }]
}
```

After, on Claude Opus 5.6 at standard speed:

```json
{
  "model": "claude-opus-5-6",
  "max_tokens": 4096,
  "messages": [{ "role": "user", "content": "..." }]
}
```

On Microsoft Foundry, the deployment sets the speed instead. For standard speed, use a `claude-opus-5-6` deployment. For fast mode, keep your `claude-opus-5-5-fast` deployment.

</Where>

</Where>

<Where from-model="opus-5-5 opus-5 opus-4-8 opus-4-7 opus-4-6 sonnet-5-5 sonnet-5" label="Claude Opus 5.5 or Claude Opus 5 or Claude Opus 4.8 or Claude Opus 4.7 or Claude Opus 4.6 or Claude Sonnet 5.5 or Claude Sonnet 5">

### Extended batch output isn’t available

On Claude Opus 5.6, a batch request with `max_tokens` (java, php: `maxTokens`; csharp, go: `MaxTokens`) [above 128,000 returns an error](https://platform.claude.com/docs/en/models/opus-5-6/whats-new-opus-5-6#extended-batch-output), even with the `output-300k-2026-03-24` beta header. On your current model, that header [raises the cap to 300,000](https://platform.claude.com/docs/en/build-with-claude/batch-processing#extended-output-beta). Request 128,000 tokens or fewer. If a workload needs longer output in a single turn, keep it on your current model.

</Where>

<Where from-model="opus-4-1" label="Claude Opus 4.1">

### Responses can stop at the context window limit

A response that fills the context window stops with `model_context_window_exceeded`. Without the `model-context-window-exceeded-2025-08-26` beta header, Claude Opus 4.1 returns a 400 error when your input plus `max_tokens` (java, php: `maxTokens`; csharp, go: `MaxTokens`) exceeds the window. Claude Opus 5.6 accepts the request if the input fits, so handle this stop reason:

<CodeGroup exclude="shell:cURL, shell:CLI">
  <CodeGroupItem language="cURL">
    This workflow needs more logic than a single shell command. Use the Anthropic SDK to run it.
  </CodeGroupItem>

  <CodeGroupItem language="CLI">
    This workflow needs more logic than a single shell command. Use the Anthropic SDK to run it.
  </CodeGroupItem>

  ```python Python
  response = client.messages.create(...)

  if response.stop_reason == "model_context_window_exceeded":
      # Handle context window limit appropriately
      pass
  ```

  ```typescript TypeScript
  const response = await client.messages.create(/* ... */);

  if (response.stop_reason === "model_context_window_exceeded") {
    // Handle context window limit appropriately
  }
  ```

  ```csharp C#
  var response = await client.Messages.Create(...);

  if (response.StopReason?.Raw() == "model_context_window_exceeded")
  {
      // Handle context window limit appropriately
  }
  ```

  ```go Go
  response, _ := client.Messages.New(ctx, params) // your existing request

  if response.StopReason == "model_context_window_exceeded" {
  	// Handle context window limit appropriately
  }
  ```

  ```java Java
  Message response = client.messages().create(...);

  StopReason reason = response.stopReason().orElse(StopReason.END_TURN);
  if (reason.equals(StopReason.of("model_context_window_exceeded"))) {
      // Handle context window limit appropriately
  }
  ```

  ```php PHP
  $response = $client->messages->create(...);

  if ($response->stopReason === 'model_context_window_exceeded') {
      // Handle context window limit appropriately
  }
  ```

  ```ruby Ruby
  response = client.messages.create(...)

  if response.stop_reason == :model_context_window_exceeded
    # Handle context window limit appropriately
  end
  ```

  ```rust Rust
  let response = client.messages().create(params).await?; // your existing request

  if response.stop_reason == Some(StopReason::ModelContextWindowExceeded) {
      // Handle context window limit appropriately
  }
  ```
</CodeGroup>

</Where>

## Other changes

These changes can affect your application even when every request succeeds:

<Where from-model="opus-5 opus-4-8 opus-4-7 opus-4-6 opus-4-5 sonnet-5-5 sonnet-5" label="Claude Opus 5 or Claude Opus 4.8 or Claude Opus 4.7 or Claude Opus 4.6 or Claude Opus 4.5 or Claude Sonnet 5.5 or Claude Sonnet 5">

* **Default effort:** The default drops from `high` to `medium`, so a request that omits [effort](https://platform.claude.com/docs/en/build-with-claude/effort) runs one level lower. Set `output_config.effort` (java, php: `outputConfig.effort`; csharp, go: `OutputConfig.Effort`) to `high` to keep your current level. You can also [test several levels](https://platform.claude.com/docs/en/models/opus-5-6/migration-guide#recommended-changes-from-claude-opus-5-5).

</Where>

<Where from-model="opus-5-5 opus-5 opus-4-8 opus-4-7 opus-4-6 opus-4-5 opus-4-1 sonnet-5-5 sonnet-5" label="Claude Opus 5.5 or Claude Opus 5 or Claude Opus 4.8 or Claude Opus 4.7 or Claude Opus 4.6 or Claude Opus 4.5 or Claude Opus 4.1 or Claude Sonnet 5.5 or Claude Sonnet 5">

* **Thinking summaries:** Each summary [arrives only after the reasoning ends](https://platform.claude.com/docs/en/build-with-claude/thinking/reference/blocks#summaries-that-dont-stream). If your interface streams summaries, [show progress another way](https://platform.claude.com/docs/en/build-with-claude/thinking/reference/blocks#showing-progress) or replace the summaries with [thinking titles](https://platform.claude.com/docs/en/build-with-claude/thinking/titles), which are in beta. If you use LiteLLM or a client that waits for text, [raise your timeout](https://platform.claude.com/docs/en/build-with-claude/thinking/reference/blocks#avoiding-timeouts).

</Where>

* **Model switches:** When a conversation [changes models](https://platform.claude.com/docs/en/build-with-claude/preserved-thinking#switching-models), keep sending its full history. The API drops any thinking block that the model can’t read, and doesn’t bill for it.

  * **To Claude Opus 5.6:** Reasoning carries over from Claude Opus 5.5, Claude Sonnet 5.6, Claude Haiku 5.5, and earlier models in those classes. Among Claude Fable and Claude Mythos models, it carries over only from Claude Fable 5.2 and Claude Mythos 5.2.
  * **From Claude Opus 5.6:** Its reasoning doesn’t carry over to any other model, even in a rollback or a refusal fallback. If you switch back, the model reads its own blocks again.

<Where from-model="opus-5-5 opus-5 opus-4-8 opus-4-7 opus-4-6 opus-4-5 opus-4-1 sonnet-5" label="Claude Opus 5.5 or Claude Opus 5 or Claude Opus 4.8 or Claude Opus 4.7 or Claude Opus 4.6 or Claude Opus 4.5 or Claude Opus 4.1 or Claude Sonnet 5">

* **Accounts:** Claude Opus 5.6’s thinking blocks [work only in the account that produced them](https://platform.claude.com/docs/en/build-with-claude/preserved-thinking#account-bound-thinking) or a linked one, and the API drops them elsewhere. If you use several accounts (organizations, on the Claude API), replay each stored conversation through its original account. To move conversations between your own organizations, ask your account team about linking them.

</Where>

* **Compaction (beta):** Claude Opus 5.6 writes long [compaction](https://platform.claude.com/docs/en/build-with-claude/compaction) summaries, so a low `max_tokens` (java, php: `maxTokens`; csharp, go: `MaxTokens`) can leave one cut off or missing. On requests that can compact, set the limit to at least 16,000. At `xhigh` or `max` effort, set it to at least 64,000.

<Where from-model="opus-5-5 opus-5 opus-4-8 opus-4-7 opus-4-6 opus-4-5 opus-4-1 sonnet-5-5 sonnet-5" label="Claude Opus 5.5 or Claude Opus 5 or Claude Opus 4.8 or Claude Opus 4.7 or Claude Opus 4.6 or Claude Opus 4.5 or Claude Opus 4.1 or Claude Sonnet 5.5 or Claude Sonnet 5">

* **Context editing (beta):** Claude 5.5 and earlier models get a warning before [context editing](https://platform.claude.com/docs/en/build-with-claude/context-editing) clears tool results, and Claude Opus 5.6 doesn’t. Check that your agent saves the results it needs in time, for example with the [memory tool](https://platform.claude.com/docs/en/agents-and-tools/tool-use/memory-tool). If it doesn’t, list the tools that return them in the [`exclude_tools` option](https://platform.claude.com/docs/en/build-with-claude/context-editing#configuration-options-for-tool-result-clearing).

</Where>

* **System messages:** In a system message right after tool results, the model might ignore text such as a decision or a handoff note. [Open with a line that introduces the text](https://platform.claude.com/docs/en/build-with-claude/mid-conversation-system-messages#placement-after-tool-results).
* **Responses with no text:** If the model answers through a tool, such as one that messages the user, the model’s response to the tool result might have no `text` block. Check that the block exists before you read it.
* **Rate limits:** On the Claude API, Claude Opus 5.6 shares its [rate limits](https://platform.claude.com/docs/en/api/rate-limits#rate-limits) with Claude Opus 5.5, including any custom limits. It has its own [ramp limit](https://platform.claude.com/docs/en/api/rate-limits#ramp-limits), so move heavy traffic gradually.

<Where from-model="opus-4-8 opus-4-7 opus-4-6 opus-4-5 opus-4-1 sonnet-5" label="Claude Opus 4.8 or Claude Opus 4.7 or Claude Opus 4.6 or Claude Opus 4.5 or Claude Opus 4.1 or Claude Sonnet 5">

### Changes from earlier releases

<Where from-model="sonnet-5" label="Claude Sonnet 5">

The [minimum cacheable prompt](https://platform.claude.com/docs/en/build-with-claude/prompt-caching#cache-limitations) drops from 1,024 tokens to 512, so shorter prompts can be cached with no code change.

</Where>

<Where from-model="opus-4-8 opus-4-7 opus-4-6 opus-4-5 opus-4-1" label="Claude Opus 4.8 or Claude Opus 4.7 or Claude Opus 4.6 or Claude Opus 4.5 or Claude Opus 4.1">

Claude Opus 5.6 also includes these changes from models released after yours:

</Where>

<Where from-model="opus-4-6 opus-4-5 opus-4-1" label="Claude Opus 4.6 or Claude Opus 4.5 or Claude Opus 4.1">

* **Tokenizer:** The same text can take up to about 35 percent more tokens. Add headroom to `max_tokens` (java, php: `maxTokens`; csharp, go: `MaxTokens`), compaction triggers, and cost estimates. Check any client-side estimates against [token counting](https://platform.claude.com/docs/en/build-with-claude/token-counting).

* **Images:** [High-resolution image support](https://platform.claude.com/docs/en/build-with-claude/vision#high-resolution-image-support-on-claude-opus-4-7) is automatic. The limits rise from 1,568 to 2,576 pixels on the long edge, and from 1,568 to 4,784 visual tokens.

  * **Cost:** A full-resolution image can use about three times as many tokens. Downsample it if you don’t need the extra detail.
  * **Coordinates:** If your code [rescales point or bounding-box coordinates](https://platform.claude.com/docs/en/build-with-claude/vision-coordinates#rescale-coordinates-when-you-cannot-pre-resize), use the higher limits. The lower ones can give wrong coordinates.

* **Progress updates:** Claude Opus 5.6 writes its own updates during long agentic tasks. If you force status messages on a schedule, such as after every three tool calls, [prompt for progress updates](https://platform.claude.com/docs/en/build-with-claude/prompt-engineering/prompting-claude-opus-5-6#user-facing-progress-updates) instead.

</Where>

<Where from-model="opus-4-5 opus-4-1" label="Claude Opus 4.5 or Claude Opus 4.1">

* **Tool input:** The model might escape Unicode characters or forward slashes differently, so read a tool call’s `input` (csharp, go: `Input`) with a standard JSON parser. <Where from-model="opus-4-1" label="Claude Opus 4.1">String parameters also keep their leading and trailing newlines, so check any tool that matches strings exactly.</Where>
* **Context window:** The [context window](https://platform.claude.com/docs/en/build-with-claude/context-windows) grows from 200k to 1M tokens, with no beta header.

</Where>

<Where from-model="opus-4-1" label="Claude Opus 4.1">

* **Earlier thinking:** Thinking blocks from earlier turns [stay in context](https://platform.claude.com/docs/en/build-with-claude/thinking/reference/context-and-caching#blocks-kept-by-model) and count as input tokens. Claude Opus 4.1 strips them.

</Where>

<Where from-model="opus-4-8 opus-4-7 opus-4-6 opus-4-5 opus-4-1" label="Claude Opus 4.8 or Claude Opus 4.7 or Claude Opus 4.6 or Claude Opus 4.5 or Claude Opus 4.1">

* **Priority Tier:** Claude Opus 5.6 doesn’t support [Priority Tier](https://platform.claude.com/docs/en/api/service-tiers#supported-models). If your organization has a commitment, plan capacity separately.
* **Prompt caching:** The [minimum cacheable prompt](https://platform.claude.com/docs/en/build-with-claude/prompt-caching#cache-limitations) drops to 512 tokens, so shorter prompts can be cached with no code change.

</Where>

<Where from-model="opus-4-7 opus-4-6 opus-4-5 opus-4-1" label="Claude Opus 4.7 or Claude Opus 4.6 or Claude Opus 4.5 or Claude Opus 4.1">

* **Browser use:** Claude Opus 5.6 supports the [browser use tool](https://platform.claude.com/docs/en/agents-and-tools/tool-use/browser-use-tool) for tasks inside webpages.

</Where>

</Where>

### Refusals and fallback

Claude Opus 5.6’s safety classifiers can decline a request. The response then has `stop_reason: "refusal"`, and `stop_details.category` (java, php: `stopDetails.category`; csharp, go: `StopDetails.Category`) gives the [refusal category](https://platform.claude.com/docs/en/build-with-claude/refusals-and-fallback/reference/categories). <Where from-model="opus-5-5" label="Claude Opus 5.5">Code that already reads a refusal needs no change.</Where> <Where from-model="sonnet-5-5" label="Claude Sonnet 5.5">The categories differ from Claude Sonnet 5.5’s, so if your code branches on them, add `cryptanalysis` and review the rest.</Where> <Where from-model="opus-5 opus-4-8 opus-4-7 opus-4-6 opus-4-5 opus-4-1 sonnet-5" label="Claude Opus 5 or Claude Opus 4.8 or Claude Opus 4.7 or Claude Opus 4.6 or Claude Opus 4.5 or Claude Opus 4.1 or Claude Sonnet 5">The following example [checks for a refusal](https://platform.claude.com/docs/en/test-and-evaluate/strengthen-guardrails/handle-streaming-refusals):</Where>

<Where from-model="opus-5 opus-4-8 opus-4-7 opus-4-6 opus-4-5 opus-4-1 sonnet-5" label="Claude Opus 5 or Claude Opus 4.8 or Claude Opus 4.7 or Claude Opus 4.6 or Claude Opus 4.5 or Claude Opus 4.1 or Claude Sonnet 5">

<CodeGroup exclude="shell:cURL, shell:CLI">
  <CodeGroupItem language="cURL">
    This workflow needs more logic than a single shell command. Use the Anthropic SDK to run it.
  </CodeGroupItem>

  <CodeGroupItem language="CLI">
    This workflow needs more logic than a single shell command. Use the Anthropic SDK to run it.
  </CodeGroupItem>

  ```python Python
  response = client.messages.create(...)

  if response.stop_reason == "refusal":
      # Handle refusal appropriately
      pass
  ```

  ```typescript TypeScript
  const response = await client.messages.create(/* ... */);

  if (response.stop_reason === "refusal") {
    // Handle refusal appropriately
  }
  ```

  ```csharp C#
  var response = await client.Messages.Create(...);

  if (response.StopReason?.Value() == StopReason.Refusal)
  {
      // Handle refusal appropriately
  }
  ```

  ```go Go
  response, _ := client.Messages.New(ctx, params) // your existing request

  if response.StopReason == anthropic.StopReasonRefusal {
  	// Handle refusal appropriately
  }
  ```

  ```java Java
  Message response = client.messages().create(...);

  StopReason reason = response.stopReason().orElse(StopReason.END_TURN);
  if (reason.equals(StopReason.REFUSAL)) {
      // Handle refusal appropriately
  }
  ```

  ```php PHP
  $response = $client->messages->create(...);

  if ($response->stopReason === 'refusal') {
      // Handle refusal appropriately
  }
  ```

  ```ruby Ruby
  response = client.messages.create(...)

  if response.stop_reason == :refusal
    # Handle refusal appropriately
  end
  ```

  ```rust Rust
  let response = client.messages().create(params).await?; // your existing request

  if response.stop_reason == Some(StopReason::Refusal) {
      // Handle refusal appropriately
  }
  ```
</CodeGroup>

</Where>

You can retry a refused request on another model. Claude Opus 5.6’s permitted fallback models are `claude-opus-5-5`, `claude-opus-5`, and `claude-opus-4-8`. Choose one of these [fallback approaches](https://platform.claude.com/docs/en/build-with-claude/refusals-and-fallback#picking-a-fallback-approach):

* **[Server-side fallback](https://platform.claude.com/docs/en/build-with-claude/refusals-and-fallback/server-side-fallback) (beta):** On a [supported platform](https://platform.claude.com/docs/en/build-with-claude/refusals-and-fallback/server-side-fallback#feature-availability), send the `server-side-fallback-2026-07-01` beta header. Set `fallbacks` (csharp, go: `Fallbacks`) to [a list of permitted models](https://platform.claude.com/docs/en/build-with-claude/refusals-and-fallback/server-side-fallback#name-your-own-fallback-models) or to `"default"`.

  * With `"default"`, [the refusal’s category decides the model](https://platform.claude.com/docs/en/build-with-claude/refusals-and-fallback/server-side-fallback/requests#default-routing). If that category has no default model, the refusal stands.
  * A `general_harms` or `reasoning_extraction` refusal stands even if you name fallback models. For `reasoning_extraction`, [change the prompt](https://platform.claude.com/docs/en/build-with-claude/refusals-and-fallback/reference/categories#reasoning-extraction) instead.

* **Client-side fallback:** Use the [SDK middleware](https://platform.claude.com/docs/en/build-with-claude/refusals-and-fallback/client-side-fallback) or [your own retry](https://platform.claude.com/docs/en/build-with-claude/refusals-and-fallback/examples/retrying-a-refused-request-on-another-model). [Fallback credit](https://platform.claude.com/docs/en/build-with-claude/fallback-credit) (beta) applies to the permitted models.

<Where from-model="opus-5-5" label="Claude Opus 5.5">In LLM development and in [cryptography and math research](https://platform.claude.com/docs/en/build-with-claude/refusals-and-fallback/reference/categories#math-research-refusals), Claude Opus 5.6 can decline more requests than Claude Opus 5.5. It might also decline some biology requests that Claude Opus 5.5 answers.</Where> <Where from-model="opus-5" label="Claude Opus 5">Claude Opus 5.6’s classifiers cover more categories than Claude Opus 5’s.</Where> <Where from-model="sonnet-5-5" label="Claude Sonnet 5.5">Claude Opus 5.6 can decline more biology requests than Claude Sonnet 5.5.</Where> Plan for [safeguard refusals](https://platform.claude.com/docs/en/build-with-claude/prompt-engineering/prompting-claude-opus-5-6#safeguard-refusals) if you work in these areas:

* **Biology research:** Refusals have the `bio` category. If they affect your organization’s life sciences work on the Claude API, apply to the [Life Sciences Verification Program](https://www.anthropic.com/news/life-sciences-verification-program).
* **LLM development:** Refusals have the `frontier_llm` category. For background, see Anthropic’s [post on AI research safeguards](https://www.anthropic.com/news/expanding-safeguards-ai-research).
* **Cryptography and math research:** Refusals have the `cryptanalysis` category.
* **Cybersecurity:** If legitimate security work gets `cyber` refusals, apply to the [Cyber Verification Program](https://support.claude.com/en/articles/14604842-real-time-cyber-safeguards-on-claude-opus-and-sonnet). The program doesn’t lift cryptography refusals.

## Recommended changes

To tune your application for Claude Opus 5.6, make these changes:

* **Test several effort levels:** A level doesn’t mean the same amount of thinking on every model. Start at `medium`, and [compare quality, cost, and latency](https://platform.claude.com/docs/en/build-with-claude/prompt-engineering/prompting-claude-opus-5-6#calibrate-effort) on your own tasks.
* **Revisit `max_tokens` (java, php: `maxTokens`; csharp, go: `MaxTokens`):** Thinking counts toward it, so a low limit can cut off a long turn. Start at 128,000 for agentic coding or 64,000 for other work at `xhigh` or `max` effort. At those limits, [stream the response](https://platform.claude.com/docs/en/api/errors#long-requests).
* **Check your tool loop:** Claude Opus 5.6 [calls server and client tools together](https://platform.claude.com/docs/en/agents-and-tools/tool-use/server-tools#mixing-server-tools-and-client-tools-in-one-turn) more often than Claude Opus 5.5. Reply to those responses with only `tool_result` blocks, or the request returns a 400 error.
* **Review your prompts:** Compared with Claude Opus 5.5, the model writes more concisely and can read more on research tasks. It can also start calling tools before it states a plan. Its [time estimates](https://platform.claude.com/docs/en/models/opus-5-6/whats-new-opus-5-6#time-estimates) usually assume that it does the work. If people will do the work, say so in the prompt. To steer these behaviors, follow [Prompting Claude Opus 5.6](https://platform.claude.com/docs/en/build-with-claude/prompt-engineering/prompting-claude-opus-5-6). <Where from-model="opus-5 opus-4-8 opus-4-7 opus-4-6 opus-4-5 opus-4-1 sonnet-5" label="Claude Opus 5 or Claude Opus 4.8 or Claude Opus 4.7 or Claude Opus 4.6 or Claude Opus 4.5 or Claude Opus 4.1 or Claude Sonnet 5">Also check any instructions tuned for your current model against [Prompting Claude Opus 5.5](https://platform.claude.com/docs/en/build-with-claude/prompt-engineering/prompting-claude-opus-5-5).</Where>

<Where from-model="opus-4-8 opus-4-7 opus-4-6 opus-4-5 opus-4-1" label="Claude Opus 4.8 or Claude Opus 4.7 or Claude Opus 4.6 or Claude Opus 4.5 or Claude Opus 4.1">

* **Try task budgets:** A [task budget](https://platform.claude.com/docs/en/build-with-claude/task-budgets) (beta) tells the model how many tokens it has for a full agentic loop. It needs the `task-budgets-2026-03-13` beta header.

</Where>

<Where from-model="opus-4-7 opus-4-6" label="Claude Opus 4.7 or Claude Opus 4.6">

* **Remove beta headers:** Claude Opus 5.6 serves its full 1M token [context window](https://platform.claude.com/docs/en/build-with-claude/context-windows) without a beta header, so remove any that you send for it.

</Where>

<Where from-model="opus-4-5 opus-4-1" label="Claude Opus 4.5 or Claude Opus 4.1">

* **Remove beta headers:** Claude Opus 5.6 needs fewer headers, so update your requests:

  * Remove `interleaved-thinking-2025-05-14`. <Where from-model="opus-4-5" label="Claude Opus 4.5">Also remove `effort-2025-11-24`.</Where> <Where from-model="opus-4-1" label="Claude Opus 4.1">Also remove `token-efficient-tools-2025-02-19` and `output-128k-2025-02-19`.</Where>
  * Replace `fine-grained-tool-streaming-2025-05-14` with `eager_input_streaming: true` on each user-defined tool that needs fine-grained streaming.
  * Once a request uses no beta feature, send it with the SDK’s standard Messages method.

</Where>

## Migration checklist

The steps differ by starting model, so select yours under **Migrating from**.

Where an item changes `system` (ruby: `system_`; csharp, go: `System`) or `tools` (csharp, go: `Tools`), apply it in new conversations. To apply it in a running one, you might need to [drop the failing blocks](https://platform.claude.com/docs/en/models/opus-5-6/migration-guide#drop-failing-blocks).

<Where from-model="opus-5-5" label="Claude Opus 5.5">

To migrate to Claude Opus 5.6, make these changes:

</Where>

<Where from-model="opus-5" label="Claude Opus 5">

To migrate to Claude Opus 5.6, make these changes:

</Where>

<Where from-model="opus-4-8" label="Claude Opus 4.8">

To migrate to Claude Opus 5.6, make these changes:

</Where>

<Where from-model="opus-4-7" label="Claude Opus 4.7">

To migrate to Claude Opus 5.6, make these changes:

</Where>

<Where from-model="opus-4-6" label="Claude Opus 4.6">

To migrate to Claude Opus 5.6, make these changes:

</Where>

<Where from-model="opus-4-5" label="Claude Opus 4.5">

To migrate to Claude Opus 5.6, make these changes:

</Where>

<Where from-model="opus-4-1" label="Claude Opus 4.1">

To migrate to Claude Opus 5.6, make these changes:

</Where>

<Where from-model="sonnet-5-5" label="Claude Sonnet 5.5">

To migrate to Claude Opus 5.6, make these changes:

</Where>

<Where from-model="sonnet-5" label="Claude Sonnet 5">

To migrate to Claude Opus 5.6, make these changes:

</Where>

<Where from-model="sonnet-5-6" label="Claude Sonnet 5.6">

To migrate to Claude Opus 5.6, make these changes:

</Where>

* Check that your platform offers Claude Opus 5.6. Then, [update the model ID](https://platform.claude.com/docs/en/models/opus-5-6/migration-guide#use-the-claude-opus-5-6-model-id) and any SDK, framework, or gateway that needs to recognize it.
* [Check your endpoint and regional prefix](https://platform.claude.com/docs/en/models/opus-5-6/migration-guide#use-the-claude-opus-5-6-model-id) on Amazon Bedrock.
* [Create a deployment hosted on Anthropic](https://platform.claude.com/docs/en/models/opus-5-6/migration-guide#use-the-claude-opus-5-6-model-id) if you use Microsoft Foundry.

<Where from-model="opus-4-6 opus-4-5 opus-4-1" label="Claude Opus 4.6 or Claude Opus 4.5 or Claude Opus 4.1">

* [Use a global or multi-region endpoint](https://platform.claude.com/docs/en/models/opus-5-6/migration-guide#use-the-claude-opus-5-6-model-id) if you call the model through Claude Models on Google Cloud (Google managed).

</Where>

<Where from-model="opus-4-8 opus-4-7 opus-4-6 sonnet-5" label="Claude Opus 4.8 or Claude Opus 4.7 or Claude Opus 4.6 or Claude Sonnet 5">

* [Use a supported advisor](https://platform.claude.com/docs/en/models/opus-5-6/migration-guide#request-requirements) with the advisor tool, and expect encrypted advice.

</Where>

<Where from-model="sonnet-5-5 sonnet-5-6" label="Claude Sonnet 5.5 or Claude Sonnet 5.6">

* [Replace any Sonnet model](https://platform.claude.com/docs/en/models/opus-5-6/migration-guide#request-requirements) that you name as an advisor or a fallback.

</Where>

* [Meet the data retention requirement](https://platform.claude.com/docs/en/models/opus-5-6/migration-guide#data-retention) if you have ZDR or use a cloud platform.

<Where from-model="opus-5 opus-4-8 opus-4-7 opus-4-6 opus-4-5 opus-4-1 sonnet-5" label="Claude Opus 5 or Claude Opus 4.8 or Claude Opus 4.7 or Claude Opus 4.6 or Claude Opus 4.5 or Claude Opus 4.1 or Claude Sonnet 5">

* [Remove the `disabled` thinking type](https://platform.claude.com/docs/en/models/opus-5-6/migration-guide#thinking-cant-be-disabled).

</Where>

<Where from-model="sonnet-5-5" label="Claude Sonnet 5.5">

* [Remove the `between_tools` thinking type](https://platform.claude.com/docs/en/models/opus-5-6/migration-guide#remove-between-tools).

</Where>

<Where from-model="opus-4-6 opus-4-5 opus-4-1" label="Claude Opus 4.6 or Claude Opus 4.5 or Claude Opus 4.1">

* [Replace thinking budgets](https://platform.claude.com/docs/en/models/opus-5-6/migration-guide#choosing-an-effort-level) with an effort level.

</Where>

<Where from-model="opus-5 opus-4-8 opus-4-7 opus-4-6 opus-4-5 opus-4-1 sonnet-5-5 sonnet-5" label="Claude Opus 5 or Claude Opus 4.8 or Claude Opus 4.7 or Claude Opus 4.6 or Claude Opus 4.5 or Claude Opus 4.1 or Claude Sonnet 5.5 or Claude Sonnet 5">

* [Handle thinking blocks](https://platform.claude.com/docs/en/models/opus-5-6/migration-guide#thinking-in-every-response) in every response, and budget for their tokens.
* [Ask for summaries](https://platform.claude.com/docs/en/models/opus-5-6/migration-guide#text-between-tool-calls) with `display` (ruby: `display_`; csharp, go: `Display`) if you show thinking or the text between tool calls.

</Where>

<Where from-model="opus-5-5 opus-5 opus-4-8 opus-4-7 opus-4-6 opus-4-5 opus-4-1 sonnet-5-5 sonnet-5" label="Claude Opus 5.5 or Claude Opus 5 or Claude Opus 4.8 or Claude Opus 4.7 or Claude Opus 4.6 or Claude Opus 4.5 or Claude Opus 4.1 or Claude Sonnet 5.5 or Claude Sonnet 5">

* [Keep earlier turns unchanged](https://platform.claude.com/docs/en/models/opus-5-6/migration-guide#keep-earlier-turns-unchanged), and send every thinking block back.
* [Pin MCP tool lists](https://platform.claude.com/docs/en/models/opus-5-6/migration-guide#keep-earlier-turns-unchanged) (beta) if you use the MCP connector.

</Where>

<Where from-model="opus-5 opus-4-8 opus-4-7 opus-4-6 opus-4-5 opus-4-1 sonnet-5" label="Claude Opus 5 or Claude Opus 4.8 or Claude Opus 4.7 or Claude Opus 4.6 or Claude Opus 4.5 or Claude Opus 4.1 or Claude Sonnet 5">

* [Replace forced tool use](https://platform.claude.com/docs/en/models/opus-5-6/migration-guide#forced-tool-use) with `auto`.

</Where>

<Where from-model="opus-4-6 opus-4-5 opus-4-1" label="Claude Opus 4.6 or Claude Opus 4.5 or Claude Opus 4.1">

* [Remove sampling parameters](https://platform.claude.com/docs/en/models/opus-5-6/migration-guide#opus-46-breaking-changes).

</Where>

<Where from-model="opus-4-5 opus-4-1" label="Claude Opus 4.5 or Claude Opus 4.1">

* [Remove prefilled assistant turns](https://platform.claude.com/docs/en/models/opus-5-6/migration-guide#breaking-changes-from-claude-opus-45).

</Where>

<Where from-model="opus-5-5 opus-5 opus-4-8 opus-4-7 opus-4-6 opus-4-5 opus-4-1 sonnet-5-5 sonnet-5" label="Claude Opus 5.5 or Claude Opus 5 or Claude Opus 4.8 or Claude Opus 4.7 or Claude Opus 4.6 or Claude Opus 4.5 or Claude Opus 4.1 or Claude Sonnet 5.5 or Claude Sonnet 5">

* [Handle output that fails your schema](https://platform.claude.com/docs/en/models/opus-5-6/migration-guide#schema-checks) if you use structured outputs or strict tools.
* [Remove nonstandard schema keywords](https://platform.claude.com/docs/en/models/opus-5-6/migration-guide#schema-keywords), such as `nullable`, from output schemas and strict tools.

</Where>

<Where from-model="opus-4-5 opus-4-1" label="Claude Opus 4.5 or Claude Opus 4.1">

* [Replace `output_format`](https://platform.claude.com/docs/en/models/opus-5-6/migration-guide#output-format) with `output_config.format` (ruby: `output_config.format_`; java, php: `outputConfig.format`; csharp, go: `OutputConfig.Format`).

</Where>

<Where from-model="opus-5 opus-4-8 opus-4-7 opus-4-6 opus-4-5 opus-4-1 sonnet-5" label="Claude Opus 5 or Claude Opus 4.8 or Claude Opus 4.7 or Claude Opus 4.6 or Claude Opus 4.5 or Claude Opus 4.1 or Claude Sonnet 5">

* [Move computer use to the toolset](https://platform.claude.com/docs/en/models/opus-5-6/migration-guide#computer-use-toolset), and update your agent loop.

</Where>

<Where from-model="opus-5-5 sonnet-5-5" label="Claude Opus 5.5 or Claude Sonnet 5.5">

* [Replace the `computer_20251124` tool](https://platform.claude.com/docs/en/models/opus-5-6/migration-guide#computer-use-on-amazon-bedrock) with the toolset on Amazon Bedrock.

</Where>

<Where from-model="opus-4-1" label="Claude Opus 4.1">

* [Update the text editor tool](https://platform.claude.com/docs/en/models/opus-5-6/migration-guide#additional-breaking-changes) if you use an earlier version.

</Where>

<Where from-model="opus-5-5 opus-5 opus-4-8 opus-4-7 opus-4-6 opus-4-5 opus-4-1 sonnet-5-5 sonnet-5" label="Claude Opus 5.5 or Claude Opus 5 or Claude Opus 4.8 or Claude Opus 4.7 or Claude Opus 4.6 or Claude Opus 4.5 or Claude Opus 4.1 or Claude Sonnet 5.5 or Claude Sonnet 5">

* [Rename any MCP server](https://platform.claude.com/docs/en/models/opus-5-6/migration-guide#mcp-server-names) that the API rejects.

</Where>

<Where from-model="opus-5-5 opus-5 opus-4-6" label="Claude Opus 5.5 or Claude Opus 5 or Claude Opus 4.6">

* [Check requests that ask for fast mode](https://platform.claude.com/docs/en/models/opus-5-6/migration-guide#fast-mode).

</Where>

<Where from-model="opus-5-5 opus-5 opus-4-8 opus-4-7 opus-4-6 sonnet-5-5 sonnet-5" label="Claude Opus 5.5 or Claude Opus 5 or Claude Opus 4.8 or Claude Opus 4.7 or Claude Opus 4.6 or Claude Sonnet 5.5 or Claude Sonnet 5">

* [Limit each batch request](https://platform.claude.com/docs/en/models/opus-5-6/migration-guide#batch-output) to 128,000 output tokens.

</Where>

<Where from-model="opus-4-1" label="Claude Opus 4.1">

* [Handle the `model_context_window_exceeded` stop reason](https://platform.claude.com/docs/en/models/opus-5-6/migration-guide#context-window-stop-reason).

</Where>

<Where from-model="opus-5 opus-4-8 opus-4-7 opus-4-6 opus-4-5 sonnet-5-5 sonnet-5" label="Claude Opus 5 or Claude Opus 4.8 or Claude Opus 4.7 or Claude Opus 4.6 or Claude Opus 4.5 or Claude Sonnet 5.5 or Claude Sonnet 5">

* [Set the effort level](https://platform.claude.com/docs/en/models/opus-5-6/migration-guide#recommended-changes) explicitly.

</Where>

<Where from-model="opus-5-5 opus-5 opus-4-8 opus-4-7 opus-4-6 opus-4-5 opus-4-1 sonnet-5-5 sonnet-5" label="Claude Opus 5.5 or Claude Opus 5 or Claude Opus 4.8 or Claude Opus 4.7 or Claude Opus 4.6 or Claude Opus 4.5 or Claude Opus 4.1 or Claude Sonnet 5.5 or Claude Sonnet 5">

* [Show progress and avoid timeouts](https://platform.claude.com/docs/en/models/opus-5-6/migration-guide#thinking-summaries) if you stream summaries, use LiteLLM, or have a client that waits for text.

</Where>

* [Keep sending the full history](https://platform.claude.com/docs/en/models/opus-5-6/migration-guide#switching-models) when a conversation changes models.

<Where from-model="opus-5-5 opus-5 opus-4-8 opus-4-7 opus-4-6 opus-4-5 opus-4-1 sonnet-5" label="Claude Opus 5.5 or Claude Opus 5 or Claude Opus 4.8 or Claude Opus 4.7 or Claude Opus 4.6 or Claude Opus 4.5 or Claude Opus 4.1 or Claude Sonnet 5">

* [Keep each conversation in its original account](https://platform.claude.com/docs/en/models/opus-5-6/migration-guide#replay-thinking-blocks-through-the-producing-account), or a linked one, if you use several accounts.

</Where>

* [Leave room for long summaries](https://platform.claude.com/docs/en/models/opus-5-6/migration-guide#compaction-max-tokens) if you use compaction.

<Where from-model="opus-5-5 opus-5 opus-4-8 opus-4-7 opus-4-6 opus-4-5 opus-4-1 sonnet-5-5 sonnet-5" label="Claude Opus 5.5 or Claude Opus 5 or Claude Opus 4.8 or Claude Opus 4.7 or Claude Opus 4.6 or Claude Opus 4.5 or Claude Opus 4.1 or Claude Sonnet 5.5 or Claude Sonnet 5">

* [Check that your agent saves tool results](https://platform.claude.com/docs/en/models/opus-5-6/migration-guide#context-editing-warning) if it uses context editing.

</Where>

* [Add an introductory line](https://platform.claude.com/docs/en/models/opus-5-6/migration-guide#system-messages-after-tool-results) if you send a decision or a handoff note in a system message after tool results.
* [Handle responses with no text](https://platform.claude.com/docs/en/models/opus-5-6/migration-guide#responses-with-no-text) if the model answers through a tool.
* [Move heavy traffic gradually](https://platform.claude.com/docs/en/models/opus-5-6/migration-guide#rate-limits) on the Claude API.

<Where from-model="opus-4-6 opus-4-5 opus-4-1" label="Claude Opus 4.6 or Claude Opus 4.5 or Claude Opus 4.1">

* [Allow for higher token counts](https://platform.claude.com/docs/en/models/opus-5-6/migration-guide#token-counting) in your limits and estimates.
* [Recheck costs and coordinates](https://platform.claude.com/docs/en/models/opus-5-6/migration-guide#image-limits) if you send images.
* [Replace forced status messages](https://platform.claude.com/docs/en/models/opus-5-6/migration-guide#behavior-changes) with progress updates.

</Where>

<Where from-model="opus-4-5 opus-4-1" label="Claude Opus 4.5 or Claude Opus 4.1">

* [Check how you read tool input](https://platform.claude.com/docs/en/models/opus-5-6/migration-guide#tool-parameter-quoting).

</Where>

<Where from-model="opus-4-8 opus-4-7 opus-4-6 opus-4-5 opus-4-1" label="Claude Opus 4.8 or Claude Opus 4.7 or Claude Opus 4.6 or Claude Opus 4.5 or Claude Opus 4.1">

* [Plan capacity without Priority Tier](https://platform.claude.com/docs/en/models/opus-5-6/migration-guide#other-differences) if you have a commitment.

</Where>

* [Plan for refusals](https://platform.claude.com/docs/en/models/opus-5-6/migration-guide#fallback-models), and set up a fallback.
* [Test several effort levels](https://platform.claude.com/docs/en/models/opus-5-6/migration-guide#recommended-changes-from-claude-opus-5-5).
* [Revisit your output token limit](https://platform.claude.com/docs/en/models/opus-5-6/migration-guide#recommended-changes-from-claude-opus-5-5).
* [Check your tool loop](https://platform.claude.com/docs/en/models/opus-5-6/migration-guide#recommended-changes-from-claude-opus-5-5) if you use both server and client tools.
* [Review your prompts](https://platform.claude.com/docs/en/models/opus-5-6/migration-guide#recommended-changes-from-claude-opus-5-5).

<Where from-model="opus-4-8 opus-4-7 opus-4-6 opus-4-5 opus-4-1" label="Claude Opus 4.8 or Claude Opus 4.7 or Claude Opus 4.6 or Claude Opus 4.5 or Claude Opus 4.1">

* [Try task budgets](https://platform.claude.com/docs/en/models/opus-5-6/migration-guide#recommended-changes-from-claude-opus-4-8) (beta) for agentic work.

</Where>

<Where from-model="opus-4-7 opus-4-6 opus-4-5 opus-4-1" label="Claude Opus 4.7 or Claude Opus 4.6 or Claude Opus 4.5 or Claude Opus 4.1">

* [Remove beta headers](https://platform.claude.com/docs/en/models/opus-5-6/migration-guide#recommended-changes-from-claude-opus-5-5) that the model doesn’t need.

</Where>

* Test in a development environment before you switch production traffic.

## More on Claude Opus 5.6

<CardGroup cols={3}>
  <Card title="Claude Opus 5.6" icon="book" href="https://platform.claude.com/docs/en/models/opus-5-6/overview">
    Model IDs, limits, and prices.
  </Card>

  <Card title="What’s new in Claude Opus 5.6" icon="sparkle" href="https://platform.claude.com/docs/en/models/opus-5-6/whats-new-opus-5-6">
    Changes from Claude Opus 5.5.
  </Card>

  <Card title="Prompting Claude Opus 5.6" icon="lightbulb" href="https://platform.claude.com/docs/en/build-with-claude/prompt-engineering/prompting-claude-opus-5-6">
    What to change in your prompts.
  </Card>
</CardGroup>